Loading
Loading

We've built separate implementations for semantic search (using vector embeddings) and lexical search (using BM25). Now it's time to combine them into a unified search pipeline that leverages the strengths of both approaches.

The Multi-Index Architecture

Both our VectorIndex and BM25Index classes share nearly identical APIs - they both have add_document() and search() methods. This consistency makes it straightforward to wrap them together in a new class called Retriever.

A user question goes to both semantic search, with embeddings and a vector database, and lexical search, then results merge.

The Retriever acts as a coordinator that forwards user queries to both indexes, collects their results, and merges them using a technique called reciprocal rank fusion.

Understanding Reciprocal Rank Fusion

Merging results from different search methods isn't as simple as just concatenating lists. Each method uses different scoring systems, so we need a way to normalize and combine their rankings fairly.

Tables of ranks 1 to 3 from VectorIndex, scored 0.234, 0.913 and 1.327, and BM25Index, scored 0.184, 0.414 and 0.781.

Here's how reciprocal rank fusion works with an example. Let's say we search for information about "INC-2023-Q4-011" and get these results:

  • VectorIndex returns: Section 2 (rank 1), Section 7 (rank 2), Section 6 (rank 3)
  • BM25Index returns: Section 6 (rank 1), Section 2 (rank 2), Section 7 (rank 3)

The VectorIndex and BM25Index ranked chunk lists merging into one table giving each text chunk its rank from both indexes.

We combine these into a single table showing each text chunk's rank from both indexes, then apply the RRF formula:

RRF_score(d) = Σ(1 / (k + rank_i(d)))

Where k is a constant (often 60, but we'll use 1 for clearer results) and rank_i(d) is the rank of document d in the i-th ranking.

Table of each chunk's rank from vector and BM25 and its RRF score, noting a higher score means a more relevant chunk.

For our example:

  • Section 2: 1.0/(1+1) + 1.0/(1+2) = 0.833
  • Section 7: 1.0/(1+2) + 1.0/(1+3) = 0.583
  • Section 6: 1.0/(1+3) + 1.0/(1+1) = 0.75

Table of three text chunks with their vector and BM25 ranks, RRF score and final rank; higher score means more relevant.

The final ranking becomes: Section 2 (0.833), Section 6 (0.75), Section 7 (0.583). This makes intuitive sense - Section 2 performed well in both indexes, so it rises to the top.

Implementation Details

The Retriever class wraps multiple search indexes and provides a unified interface:

python
class Retriever:
    def __init__(self, *indexes: SearchIndex):
        if len(indexes) == 0:
            raise ValueError("At least one index must be provided")
        self._indexes = list(indexes)
    
    def add_document(self, document: Dict[str, Any]):
        for index in self._indexes:
            index.add_document(document)
    
    def search(self, query_text: str, k: int = 1, k_rrf: int = 60):
        # Get results from all indexes
        all_results = []
        for idx, results in enumerate(all_results):
            for rank, (doc, _) in enumerate(results):
                # Track document ranks across indexes
                # Apply RRF scoring formula
        # Return merged and sorted results

The key insight is that by maintaining consistent APIs across different search implementations, we can easily combine them without tight coupling.

Testing the Hybrid Approach

Remember our earlier problem where searching for "what happened with INC-2023-Q4-011?" returned unexpected results from the vector-only approach? The cybersecurity incident (Section 10) came first, but financial analysis (Section 3) came second instead of the more relevant software engineering section.

With our hybrid retriever, we now get much better results:

  • Section 10: Cybersecurity Analysis - Incident Response Report (most relevant)
  • Section 2: Software Engineering - Project Phoenix Stability Enhancements (second most relevant)
  • Section 5: Legal Developments (third)

This demonstrates how combining semantic and lexical search can overcome the limitations of either approach used alone.

Extensibility

Retriever diagram: a user question goes to VectorIndex and BM25Index, whose results merge, plus a placeholder ???Index.

The beauty of this architecture is its extensibility. Since all indexes implement the same SearchIndex protocol with add_document() and search() methods, you can easily add new search methodologies:

Retriever wrapping VectorIndex and BM25Index: the question about INC-2023-Q4-011 goes to both, whose results are merged.

Want to add a keyword-based index? A graph-based search? A specialized domain index? Just implement the same interface and the Retriever will automatically incorporate it into the fusion process.

This modular approach keeps each search implementation focused and testable while providing a clean way to combine their strengths in the final system.