Loading
Loading

A typical prompt evaluation workflow follows five key steps that help you systematically improve your prompts through objective measurement. While there are many different ways to assemble these workflows and various open source and paid tools available, understanding the core process helps you start small and scale up as needed.

The five steps of the prompt eval workflow, from drafting a prompt to changing the prompt and repeating, described below.

Step 1: Draft a Prompt

Start by writing an initial prompt that you want to improve. For this example, we'll use a simple prompt:

python
prompt = f"""
Please answer the user's question:

{question}
"""

The initial prompt draft shown above, with a note that we will not know if it is effective until we evaluate it objectively.

This basic prompt will serve as our baseline for testing and improvement.

Step 2: Create an Eval Dataset

Your evaluation dataset contains sample inputs that represent the types of questions or requests your prompt will handle in production. The dataset should include questions that will be interpolated into your prompt template.

The eval workflow at the Create an Eval Dataset step: a "Question" column holding the three questions listed below.

For this example, our dataset includes three questions:

  • "What's 2+2?"
  • "How do I make oatmeal?"
  • "How far away is the Moon?"

In real-world evaluations, you might have tens, hundreds, or even thousands of records. You can assemble these datasets by hand or use Claude to generate them for you.

Step 3: Feed Through Claude

Take each question from your dataset and merge it with your prompt template to create complete prompts. Then send each one to Claude to get responses.

A prompt with a question placeholder, three test questions such as "What's 2+2?", and Claude's replies such as "2 + 2 = 4".

For example, the first question becomes:

Please answer the user's question:
What's 2+2?

Claude might respond with "2 + 2 = 4" for the math question, provide oatmeal cooking instructions for the second question, and give the distance to the Moon for the third.

Step 4: Feed Through a Grader

The grader evaluates the quality of Claude's responses by examining both the original question and Claude's answer. This step provides objective scoring, typically on a scale from 1 to 10, where 10 represents a perfect answer and lower scores indicate room for improvement.

Grader stage of the eval pipeline highlighted: the three question and answer pairs go into a grader, scored 10, 4 and 9.

In our example, the grader might assign:

  • Math question: 10 (perfect answer)
  • Oatmeal question: 4 (needs improvement)
  • Moon question: 9 (very good answer)

The average score across all questions gives you an objective measurement: (10 + 4 + 9) ÷ 3 = 7.66

Step 5: Change Prompt and Repeat

Now that you have a baseline score, you can modify your prompt and run the entire process again to see if your changes improve performance.

The five-step eval workflow with the last step, "Change Prompt and Repeat", highlighted and the revised prompt shown below.

For example, you might add more guidance to your prompt:

python
prompt = f"""
Please answer the user's question:

{question}

Answer the question with ample detail
"""

After running this improved prompt through the same evaluation process, you might get a higher average score of 8.7, indicating that the additional instruction helped Claude provide better responses.

Prompt Scoring

The key benefit of this workflow is getting objective measurements of prompt performance. You can:

  • Compare different prompt versions numerically
  • Use the version with the best score
  • Continue iterating to find even better approaches

Prompt v1 scored 7.66, and prompt v2, which adds "Answer the question with ample detail", scored 8.7.

This systematic approach removes guesswork from prompt engineering and gives you confidence that your changes are actually improvements rather than just different variations.