Loading
Loading

Resources in MCP allow your server to expose data that can be directly included in prompts, rather than requiring tool calls to access information. This creates a more efficient way to provide context to AI models like Claude.

Understanding Resource Requests

When you've defined resources on your MCP server, your client needs a way to request and use them. The client acts as a bridge between your application and the MCP server, handling the communication and data parsing automatically.

The MCP client sends a ReadResourceRequest for docs://documents and the MCP server returns a ReadResourceResult of doc names.

The flow is straightforward: when a user wants to reference a document (like typing "@report.pdf"), your application uses the MCP client to fetch that resource from the server and include its contents directly in the prompt sent to Claude.

Implementing Resource Reading

The core functionality requires a read_resource function in your MCP client. This function takes a URI parameter identifying which resource to fetch:

python
async def read_resource(self, uri: str) -> Any:
    result = await self.session().read_resource(AnyUrl(uri))
    resource = result.contents[0]

The response from the MCP server contains a contents list. You typically only need the first element, which contains the actual resource data along with metadata like the MIME type.

Handling Different Content Types

Resources can return different types of content, so your client needs to parse them appropriately. The MIME type tells you how to handle the data:

python
if isinstance(resource, types.TextResourceContents):
    if resource.mimeType == "application/json":
        return json.loads(resource.text)
    
    return resource.text

This approach ensures that JSON resources are properly parsed into Python objects, while plain text resources are returned as strings. The MIME type acts as your hint for determining the correct parsing strategy.

Required Imports

To make this work properly, you'll need these imports in your MCP client:

python
import json
from pydantic import AnyUrl

The json module handles parsing JSON responses, while AnyUrl ensures proper type handling for the URI parameter.

Testing Resource Access

Once implemented, you can test the functionality through your CLI application. When you type something like "What's in the @report.pdf document?", the system should:

  • Show available resources in an autocomplete list
  • Allow you to select a resource
  • Fetch the resource content automatically
  • Include that content in the prompt to Claude

MCP Inspector reading docs://documents/report.pdf, whose text is "The report details the state of a 20m condenser tower".

The key advantage is that Claude receives the document content directly in the prompt, eliminating the need for tool calls to access the information. This makes interactions faster and more efficient.

Integration with Your Application

Remember that the MCP client code you write gets used by other parts of your application. The read_resource function becomes a building block that other components can call to fetch document contents, list available resources, or integrate resource data into prompts.

This separation of concerns keeps your code clean: the MCP client handles communication with the server, while your application logic focuses on how to use that data effectively.