Loading
Loading

Agents represent a shift from the structured workflows we've been working with. While workflows are perfect when you know the exact steps needed to complete a task, agents shine when you're not sure what those steps should be. Instead of defining a rigid sequence, you give Claude a goal and a set of tools, then let it figure out how to combine those tools to achieve the objective.

Goal and tools feed into Claude, which plans to use them; reliable, economical task completion is often harder with agents.

This flexibility makes agents attractive for building applications that need to handle varied, unpredictable tasks. You can create an agent once, ensure it works reasonably well, and then deploy it to solve a wide range of problems. However, this flexibility comes with trade-offs in reliability and cost that we'll explore later.

How Tools Make the Agent

The real power of agents lies in their ability to combine simple tools in unexpected ways. Consider a basic set of datetime tools:

Table of the three datetime tools listed below, under the point that we rely on Claude to combine different tools.

  • get_current_datetime - Gets the current date and time
  • add_duration_to_datetime - Adds time to a given date
  • set_reminder - Creates a reminder for a specific time

These tools seem simple individually, but Claude can chain them together to handle surprisingly complex requests:

Six tasks mapped to tool chains, such as a dated reminder to set_reminder and a 1000th birthday to add_duration_to_datetime.

For "What's the time?", Claude simply calls get_current_datetime. But for "What day of the week is it in 11 days?", it chains get_current_datetime followed by add_duration_to_datetime. For setting a gym reminder next Wednesday, it might use all three tools in sequence.

Claude can even recognize when it needs more information. If you ask "When does my 90-day warranty expire?", it knows to ask when you purchased the item before calculating the expiration date.

Tools Should Be Abstract

The key insight for building effective agents is providing reasonably abstract tools rather than hyper-specialized ones. Claude Code demonstrates this principle perfectly.

Tools Claude Code has, including LS and WebFetch, versus tools it does not have such as Run Tests and Create Migration.

Claude Code has access to generic, flexible tools like:

  • bash - Run any command
  • read - Read any file
  • write - Create any file
  • edit - Modify files
  • glob - Find files
  • grep - Search file contents

It notably doesn't have specialized tools like "refactor code" or "install dependencies." Instead, Claude figures out how to use the basic tools to accomplish these complex tasks. This abstraction allows it to handle countless programming scenarios that the developers never explicitly planned for.

Best Practice: Combinable Tools

When designing agents, provide tools that Claude can combine in creative ways. For example, a social media video agent might include:

The four tools for a social media video agent: bash, generate_image, text_to_speech and post_media, listed below.

  • bash - Access to FFMPEG for video processing
  • generate_image - Create images from prompts
  • text_to_speech - Convert text to audio
  • post_media - Upload content to social platforms

This tool set enables both simple workflows (create and post a video) and more interactive experiences where the agent might generate a sample image first, get user approval, then proceed with video creation.

Two Marketing Agent chats: one to create and post a Python video, one where the agent offers an image and asks if it works.

The agent can adapt its approach based on user feedback and preferences, something that would be difficult to achieve with a rigid workflow. This flexibility is what makes agents powerful for building dynamic, user-responsive applications.