Loading
Loading

Workflows and agents are strategies for handling user tasks that can't be completed by Claude in a single request. You've actually been creating both throughout this course - when you used tools and let Claude figure out how to complete tasks, that was an agent.

When to Use Workflows vs Agents

Side-by-side definitions of workflows and agents and when to use each, described below.

The decision comes down to how well you understand the task:

  • Use workflows when you can picture the exact flow or steps that Claude should go through to solve a problem, or when your app's UX constrains users to a set of tasks
  • Use agents when you're not sure exactly what task or task parameters you'll give to Claude

Workflows are a series of calls to Claude meant to solve a specific problem through a predetermined series of steps. Agents give Claude a goal and a set of tools, expecting Claude to figure out how to complete the goal through the provided tools.

Example: Image to CAD Workflow

The four-step image to CAD workflow listed below, with the grading step looping back to the modeling step, then Done.

Let's look at a practical workflow example. Imagine building a web app where users drag and drop an image of a metal part, and you create a STEP file (an industry standard for 3D models) from it.

Since we have a pretty good idea of exactly what to do when a user supplies an image file, and we can easily write all of this out with code as a predefined series of steps, this makes a perfect workflow candidate.

The four-step image to CAD workflow listed below, with the grading step looping back to the modeling step, then Done.

Here's how the workflow breaks down:

  1. Feed an image into Claude, asking it to describe the object
  2. Based on the description, ask Claude to use the CadQuery library to model the object
  3. Create a rendering
  4. Ask Claude to grade the rendering against the original image. If there are issues, fix them

The Evaluator-Optimizer Pattern

Evaluator-optimizer loop: Input to Producer, Submission to Grader, then Feedback back to Producer or Accepted to Output.

This modeling workflow is an example of an evaluator-optimizer pattern. Here's how it works:

  • Producer: Takes input and creates output (Claude using CadQuery to model the part and create a rendering)
  • Grader: Evaluates the output against some criteria
  • Feedback loop: If the grader doesn't accept the output, feedback goes back to the producer for improvement
  • Iteration: The cycle repeats until the grader accepts the output

Why Learn Workflow Patterns

The goal of identifying different workflows is to give you a set of repeatable recipes for implementing your own features. The Evaluator-Optimizer is one workflow pattern that has worked well for other engineers - consider using it in your own app!

Remember, identifying workflows doesn't inherently do anything for us - we still have to write the actual code to implement them. But these patterns have proven successful for many engineers, so they're worth understanding and applying to your own projects.