Loading

Anthropic apps: Claude Code and computer use

Lesson 572 min
Loading

In this module, we'll explore two powerful applications built by Anthropic: Claude Code and Computer Use. These aren't just useful tools on their own - they're perfect examples of AI agents in action. By understanding how they work, you'll get a solid foundation for building your own agents later.

Our Plan

Three-stage plan: Claude Code, then Computer Use, then Agents, with each stage described below.

We'll follow a progression that builds your understanding step by step:

  • Claude Code - Start with this agentic coding assistant that runs in your terminal
  • Computer Use - Explore this set of tools that lets Claude interact with desktop applications
  • Agents - Understand what makes these applications successful as agents

Claude Code

Claude Code is a terminal-based coding assistant that can help you with various programming tasks. Think of it as having Claude available right in your command line, ready to:

  • Edit files and fix bugs
  • Answer coding questions
  • Help with development workflows

We'll walk through the complete setup process and then use Claude Code on a small sample project so you can see exactly how it operates in practice.

Computer Use

Computer Use takes Claude's capabilities much further. It's a collection of tools that allow Claude to interact with a full desktop computer environment. This means Claude can:

  • Access websites and browse the internet
  • Interact with desktop applications
  • Perform tasks that require visual interface navigation

This dramatically expands what's possible compared to text-only interactions.

Why These Matter for Agents

Both Claude Code and Computer Use serve as excellent case studies for understanding agents. They demonstrate key principles that make agents effective:

  • Tool integration and usage
  • Multi-step task execution
  • Environmental interaction
  • Autonomous problem-solving

By examining these real-world implementations, you'll gain insights into what makes Claude Code and Computer Use successful, which will inform your own agent development work.

Let's start with the setup process for Claude Code in the next section.