Loading
Loading

When building RAG pipelines, you'll quickly discover that semantic search alone doesn't always return the best results. Sometimes you need exact term matches that semantic search might miss. The solution is to combine semantic search with lexical search using a technique called BM25.

The Problem with Semantic Search Alone

Let's say you're searching for a specific incident ID like "INC-2023-Q4-011" in a document. While semantic search excels at understanding context and meaning, it might return sections that are semantically related but don't actually contain the exact term you're looking for.

A user question goes to both semantic search, with embeddings and a vector database, and lexical search, then results merge.

In the example above, semantic search returned the cybersecurity section (which does contain the incident ID) but also returned a financial analysis section that doesn't mention the incident at all. This happens because semantic search focuses on conceptual similarity rather than exact term matching.

Hybrid Search Strategy

The solution is to run both semantic and lexical searches in parallel, then merge the results. This gives you the best of both worlds:

A user question goes to both semantic search, with embeddings and a vector database, and lexical search, then results merge.

  • Semantic search finds conceptually related content using embeddings
  • Lexical search finds exact term matches using classic text search
  • Merged results combine both approaches for better accuracy

How BM25 Works

BM25 (Best Match 25) is a popular algorithm for lexical search in RAG systems. Here's how it processes a search query:

Diagram of the four BM25 steps for the query "a INC-2023-Q4-011", described step by step below.

Step 1: Tokenize the query Break the user's question into individual terms. For example, "a INC-2023-Q4-011" becomes ["a", "INC-2023-Q4-011"].

Step 2: Count term frequency See how often each term appears across all your documents. Common words like "a" might appear 5 times, while specific terms like "INC-2023-Q4-011" might appear only once.

Step 3: Weight terms by importance Terms that appear less frequently get higher importance scores. The word "a" gets low importance because it's common, while "INC-2023-Q4-011" gets high importance because it's rare.

Step 4: Find best matches Return documents that contain more instances of the higher-weighted terms.

Here's how to set up a basic BM25 search system:

python
# 1. Chunk your text by sections
chunks = chunk_by_section(text)

# 2. Create a BM25 store and add documents
store = BM25Index()
for chunk in chunks:
    store.add_document({"content": chunk})

# 3. Search the store
results = store.search("What happened with INC-2023-Q4-011?", 3)

# Print results
for doc, distance in results:
    print(distance, "\n", doc["content"][:200], "\n----\n")

When you run this search, you'll get much better results than semantic search alone. The BM25 algorithm prioritizes sections that actually contain your specific search terms, especially rare terms like incident IDs.

BM25 search output listing Software Engineering at about 0.27, Cybersecurity Analysis at 0.33 and Methodology at 0.94.

Notice how the results now properly prioritize the Software Engineering section and Cybersecurity section - both of which actually contain the incident ID you're searching for.

Why This Works Better

BM25 excels at finding exact matches because it:

  • Gives higher weight to rare, specific terms
  • Ignores common words that don't add search value
  • Focuses on term frequency rather than semantic meaning
  • Works especially well for technical terms, IDs, and specific phrases

The key insight is that both search methods have complementary strengths. Semantic search understands context and meaning, while lexical search ensures you don't miss exact term matches. By combining them, you create a more robust search system that handles both conceptual queries and specific lookups effectively.

In the next step, you'll learn how to merge results from both search systems to create a unified hybrid search experience.