Loading

When Claude answers questions based on documents you provide, users might assume it's just drawing from its training data. But what if Claude could show exactly where it found specific information? That's where citations come in - a powerful feature that lets Claude reference specific parts of your source documents and show users exactly where each piece of information comes from.

Why Citations Matter

Imagine asking Claude about how Earth's atmosphere formed and getting a detailed answer. Without citations, users have no way to verify the information or understand that Claude is actually referencing a specific document you provided. Citations solve this transparency problem by creating a clear trail from Claude's response back to your source material.

Enabling Citations

To enable citations, you need to modify your document message structure. Add two new fields to your document block:

python
{
    "type": "document",
    "source": {
        "type": "base64",
        "media_type": "application/pdf",
        "data": file_bytes,
    },
    "title": "earth.pdf",
    "citations": { "enabled": True }
}

The title field gives your document a readable name, while citations: {"enabled": True} tells Claude to track where it finds information.

Understanding Citation Structure

When citations are enabled, Claude's response becomes more complex. Instead of simple text, you get structured data that includes citation information for each claim.

Each citation contains several key pieces of information:

  • cited_text - The exact text from your document that supports Claude's statement
  • document_index - Which document Claude is referencing (useful when you provide multiple documents)
  • document_title - The title you assigned to the document
  • start_page_number - Where the cited text begins
  • end_page_number - Where the cited text ends

Building User Interfaces with Citations

The real power of citations comes from building user interfaces that make this information accessible. You can create interactive elements where users can hover over citation markers to see exactly where information came from.

This creates a transparent experience where users can:

  • See that Claude's answers are grounded in actual source material
  • Verify the information by checking the original document
  • Understand the context around each cited piece of information

Citations with Plain Text

Citations aren't limited to PDF documents. You can also use them with plain text sources. When working with text, modify your document structure like this:

python
{
    "type": "document", 
    "source": {
        "type": "text",
        "media_type": "text/plain",
        "data": article_text,
    },
    "title": "earth_article",
    "citations": { "enabled": True }
}

With plain text sources, instead of page numbers, you'll get character positions that pinpoint exactly where in the text Claude found each piece of information.

When to Use Citations

Citations are particularly valuable when:

  • Users need to verify information for accuracy
  • You're working with authoritative documents that users should be able to reference
  • Transparency about information sources is critical for your application
  • Users might want to explore the broader context around specific facts

By implementing citations, you transform Claude from a "black box" that provides answers into a transparent research assistant that shows its work. This builds user trust and enables them to dive deeper into your source materials when needed.