Claude Code is a terminal-based coding assistant that runs directly in your command line. Think of it as having Claude available right in your terminal to help with any coding task you're working on.

What Claude Code Can Do
Claude Code comes with a comprehensive set of tools to help with your development workflow:
- File operations - Search, read, and edit files in your project
- Terminal access - Run commands directly from the conversation
- Web access - Search documentation, fetch code examples, and more
- MCP Server support - Add additional tools by connecting MCP servers
The MCP integration is particularly powerful because it means you can extend Claude Code's capabilities by adding specialized tools for databases, APIs, or any other services you work with.
Claude Code works across macOS, Windows (natively or inside WSL), and Linux, so you can use it regardless of your development environment.
Installation

Getting Claude Code set up takes just two steps:
- Install Claude Code by following Step 1 of the Claude Code quickstart(opens in new tab)
- Start and login by running
claudein your terminal
When you run the claude command for the first time, it will prompt you to log in to your Anthropic account. The full setup guide is available at docs.anthropic.com if you need more detailed instructions.
Once you're set up, you'll have Claude available directly in your terminal, ready to help with any coding project or task you're working on.
You can also use Claude Code without a terminal. The Claude desktop app(opens in new tab) includes it in its Code tab, on a Pro, Max, Ultra, Team, or Enterprise plan. Later lessons in this course use the claude command, so install it in your terminal to follow along.