Loading
Loading

When evaluating AI models that generate code, you need more than just checking if the response makes sense. You also need to verify that the generated code actually has valid syntax and follows the correct format. This is where code-based grading comes in.

How Code Grading Works

Code grading validates two key aspects of AI-generated responses:

Format and Valid Syntax grouped under the code grader and Task Following under the model grader, described below.

  • Format - The response should return only the requested code type (Python, JSON, or Regex) without explanations
  • Valid Syntax - The generated code should actually parse correctly as the intended language
  • Task Following - The response should directly address what was asked and be accurate

The first two criteria are handled by the code grader, while task following is evaluated by the model grader. Together, they provide a comprehensive evaluation.

Syntax Validation Functions

To check if generated code has valid syntax, you can create three helper functions that attempt to parse the output:

The three validators below parse output as JSON, parse it to a Python abstract syntax tree, or compile it as a regex.

python
import ast
import json
import re

def validate_json(text):
    try:
        json.loads(text.strip())
        return 10
    except json.JSONDecodeError:
        return 0

def validate_python(text):
    try:
        ast.parse(text.strip())
        return 10
    except SyntaxError:
        return 0

def validate_regex(text):
    try:
        re.compile(text.strip())
        return 10
    except re.error:
        return 0

Each function tries to parse the text as its respective format. If parsing succeeds, it returns a perfect score of 10. If it fails with an error, the syntax is invalid and returns 0.

Dataset Format Requirements

For the code grader to know which validator to use, your test cases need to specify the expected output format:

json
{
    "task": "Create a Python function to validate an AWS IAM username",
    "format": "python"
}

You can update your dataset generation prompt to automatically include this format field by adding it to the example output structure.

Improving Prompt Clarity

To get better results from your AI model, make your prompt instructions more specific about the expected output format:

* Respond only with Python, JSON, or a plain Regex
* Do not add any comments or commentary or explanation

You can also use a pre-filled assistant message with code blocks to encourage the model to return just the raw code:

python
add_assistant_message(messages, "```code")
output = chat(messages, stop_sequences=["```"])

This tells Claude to start generating code content without having to specify whether it's Python, JSON, or Regex ahead of time.

Combining Scores

First, pick the validator that matches each test case:

python
def grade_syntax(output, test_case):
    if test_case["format"] == "json":
        return validate_json(output)
    if test_case["format"] == "python":
        return validate_python(output)
    return validate_regex(output)

The final step is merging the model grader score with the code grader score. A simple approach is to take the average inside run_test_case:

python
model_grade = grade_by_model(test_case, output)
model_score = model_grade["score"]
syntax_score = grade_syntax(output, test_case)

score = (model_score + syntax_score) / 2

This gives equal weight to both content quality and technical correctness. You might adjust these weights based on what matters more for your specific use case.

Testing Your Implementation

Once you've implemented code grading, run your evaluation to get a baseline score. The score itself isn't inherently good or bad - what matters is whether you can improve it by refining your prompts. This gives you a quantitative way to measure prompt engineering progress rather than relying on subjective assessment.