Loading

Code execution and the Files API

Lesson 4610 min
Loading

The Anthropic API offers two powerful features that work exceptionally well together: the Files API and Code Execution. While they might seem separate at first, combining them opens up some really interesting possibilities for delegating complex tasks to Claude.

Files API

The Files API provides an alternative way to handle file uploads. Instead of encoding images or PDFs directly in your messages as base64 data, you can upload files ahead of time and reference them later.

Our server sends Claude raw image data and the text "What do you see in this image?", and Claude replies "I see a tall tree".

Here's how it works:

  • Upload your file (image, PDF, text, etc.) to Claude using a separate API call
  • Receive a file metadata object containing a unique file ID
  • Reference that file ID in future messages instead of including raw file data

Our server sends the file ID in an image block plus "What do you see in this image?", and Claude replies "I see a tall tree".

This approach is particularly useful when you want to reference the same file multiple times or when working with larger files that would be cumbersome to include in every request.

Code Execution Tool

Code execution is a server-based tool that doesn't require you to provide an implementation. You simply include a predefined tool schema in your request, and Claude can optionally execute Python code in an isolated Docker container.

Our server asks Claude for PI to the 50th decimal place; Claude returns code, the result "3.1415926535" and a text answer.

Key characteristics of the code execution environment:

  • Runs in an isolated Docker container
  • No network access (can't make external API calls)
  • Claude can execute code multiple times during a single conversation
  • Results are captured and interpreted by Claude for the final response

Combining Files API and Code Execution

The real power comes from using these features together. Since the Docker containers have no network access, the Files API becomes the primary way to get data in and out of the execution environment.

Workflow listed below: a user message with a container upload block and text, then Claude's reply of code, results and text.

Here's a typical workflow:

  1. Upload your data file (like a CSV) using the Files API
  2. Include a container upload block in your message with the file ID
  3. Ask Claude to analyze the data
  4. Claude writes and executes code to process your file
  5. Claude can generate outputs (like plots) that you can download

Practical Example

Let's look at a real example using streaming service data. The CSV file contains user information including subscription tiers, viewing habits, and whether they've churned (canceled their subscription).

streaming.csv file with columns such as UserID, SubscriptionTier and TotalViewingHoursLastMonth, and rows from USER_00001.

First, upload the file using a helper function:

python
file_metadata = upload('streaming.csv')

Then create a message that includes both the uploaded file and a request for analysis:

python
messages = []
add_user_message(
    messages,
    [
        {
            "type": "text",
            "text": """Run a detailed analysis to determine major drivers of churn.
            Your final output should include at least one detailed plot summarizing your findings."""
        },
        {"type": "container_upload", "file_id": file_metadata.id},
    ],
)

chat(
    messages,
    tools=[{"type": "code_execution_20250825", "name": "code_execution"}]
)

Understanding the Response

When Claude uses code execution, the response contains multiple types of blocks:

  • Text blocks - Claude's analysis and explanations
  • Server tool use blocks - The actual code Claude decided to run
  • Code execution tool result blocks - Output from running the code

Printed response: a text block about churn drivers, a server tool use block whose code imports pandas, then a tool result.

Claude might execute code multiple times during a single response, iteratively building up its analysis. Each execution cycle includes the code and its results.

Downloading Generated Files

One of the most powerful features is Claude's ability to generate files (like plots or reports) and make them available for download. When Claude creates a visualization, it gets stored in the container and you can download it using the Files API.

Look for blocks with type: "bash_code_execution_output" in the response - these contain file IDs for generated content:

python
download_file("file_id_from_response")

Downloaded multi-panel churn analysis plot: 500 users, 38.6% churn rate, top churn driver customer service interactions.

The result is a comprehensive analysis with professional visualizations that would have taken significant manual coding to produce.

Beyond Data Analysis

While data analysis is a natural fit, the combination of Files API and code execution opens up many possibilities:

  • Image processing and manipulation
  • Document parsing and transformation
  • Mathematical computations and modeling
  • Report generation with custom formatting

The key is that you can delegate complex, computational tasks to Claude while maintaining control over the inputs and outputs through the Files API. This creates a powerful workflow where Claude becomes your coding assistant that can actually execute and iterate on solutions.