Loading
Loading

Prompts in MCP servers let you define pre-built, high-quality instructions that clients can use instead of writing their own prompts from scratch. Think of them as carefully crafted templates that give better results than what users might come up with on their own.

Why Use Prompts?

Let's say you want Claude to reformat a document into markdown. A user could just type "convert report.pdf to markdown" and it would work fine. But they'd probably get much better results with a thoroughly tested prompt that includes specific instructions about formatting, structure, and output requirements.

The user's one-line prompt beside a tested prompt that sets a document conversion role, formatting rules and analysis tags.

The key insight is that while users can accomplish these tasks on their own, they'll get more consistent and higher-quality results when using prompts that have been carefully developed and tested by the MCP server authors.

How Prompts Work

Prompts define a set of user and assistant messages that clients can use directly. When a client requests a prompt, your server returns a list of messages that can be sent straight to Claude.

An MCP server containing a prompt named "format", whose format_document function returns a list of messages, shown below.

The basic structure looks like this:

  • Define prompts using the @mcp.prompt() decorator
  • Add a name and description for each prompt
  • Return a list of messages that form the complete prompt
  • These prompts should be high quality, well-tested, and relevant to your MCP server's purpose

Building a Format Command

Here's how to implement a document formatting prompt. First, you'll need to import the base message types:

python
from mcp.server.fastmcp.prompts import base

Then define your prompt function:

python
@mcp.prompt(
    name="format",
    description="Rewrites the contents of the document in Markdown format."
)
def format_document(
    doc_id: str = Field(description="Id of the document to format")
) -> list[base.Message]:
    prompt = f"""
Your goal is to reformat a document to be written with markdown syntax.

The id of the document you need to reformat is:

{doc_id}


Add in headers, bullet points, tables, etc as necessary. Feel free to add in extra formatting.
Use the 'edit_document' tool to edit the document. After the document has been reformatted...
"""
    
    return [
        base.UserMessage(prompt)
    ]

Testing Your Prompts

You can test prompts using the MCP Inspector. Navigate to the Prompts section, select your prompt, and provide any required parameters. The inspector will show you the generated messages that would be sent to Claude.

MCP Inspector showing the "format" prompt with doc_id outlook.pdf and the Get Prompt result, one message with role "user".

This lets you verify that your prompt interpolates variables correctly and produces the expected message structure before using it in a real application.

Best Practices

When creating prompts for your MCP server:

  • Focus on tasks that are central to your server's purpose
  • Write detailed, specific instructions rather than vague requests
  • Test your prompts thoroughly with different inputs
  • Include clear descriptions so users understand what each prompt does
  • Consider how the prompt will work with your server's tools and resources

Remember that prompts are meant to provide value that users couldn't easily get on their own - they should represent your expertise in the domain your MCP server covers.