Loading
Loading

Resources in MCP servers allow you to expose data to clients, similar to GET request handlers in a typical HTTP server. They're perfect for scenarios where you need to fetch information rather than perform actions.

Understanding Resources Through an Example

Let's say you want to build a document mention feature where users can type @document_name to reference files. This requires two operations:

  • Getting a list of all available documents (for autocomplete)
  • Fetching the contents of a specific document (when mentioned)

An "@" typed in a chat prompt opens a list of documents, such as deposition.md and spec.md, each labeled "Resource".

When a user types @, you need to show available documents. When they submit a message with a mention, you automatically inject that document's content into the prompt sent to Claude.

Typing an at sign lists documents such as design.md, each labeled "Resource", and a mention injects report.pdf contents.

How Resources Work

Resources follow a request-response pattern. Your client sends a ReadResourceRequest with a URI, and the MCP server responds with the data. The URI acts like an address for the resource you want to access.

Diagram of one MCP server containing two resource definitions, list_docs and fetch_doc, shown in the code below.

Types of Resources

There are two types of resources:

Decorator code for a direct resource with no parameters in its URI and a templated resource with doc_id, described below.

  • Direct Resources: Static URIs that don't change, like docs://documents
  • Templated Resources: URIs with parameters, like docs://documents/{doc_id}

For templated resources, the Python SDK automatically parses parameters from the URI and passes them as keyword arguments to your function.

Implementing Resources

Resources are defined using the @mcp.resource() decorator. Here's how to create both types:

Direct Resource (List Documents)

python
@mcp.resource(
    "docs://documents",
    mime_type="application/json"
)
def list_docs() -> list[str]:
    return list(docs.keys())

Templated Resource (Fetch Document)

python
@mcp.resource(
    "docs://documents/{doc_id}",
    mime_type="text/plain"
)
def fetch_doc(doc_id: str) -> str:
    if doc_id not in docs:
        raise ValueError(f"Doc with id {doc_id} not found")
    return docs[doc_id]

MIME Types

Resources can return any type of data - strings, JSON, binary, etc. The mime_type parameter gives clients a hint about what kind of data you're returning:

  • application/json - Structured JSON data
  • text/plain - Plain text content
  • Any other valid MIME type for different data formats

The MCP Python SDK automatically serializes your return values. You don't need to manually convert to JSON strings.

Testing Resources

You can test your resources using the MCP Inspector. Run your server with:

bash
uv run mcp dev mcp_server.py

Then connect to the inspector in your browser. You'll see:

MCP Inspector Resources tab, with docs://documents listed under Resources and nothing listed under Resource Templates.

  • Resources: Lists your direct/static resources
  • Resource Templates: Shows templated resources that accept parameters

Click on any resource to test it and see the exact response structure your client will receive.

MCP Inspector Resources tab: reading docs://documents returns a JSON list of file names such as deposition.md and plan.md.

Key Points

  • Resources expose data, tools perform actions
  • Use direct resources for static data, templated resources for parameterized queries
  • MIME types help clients understand response format
  • The SDK handles serialization automatically
  • Parameter names in templated URIs become function arguments

Resources provide a clean way to make data available to MCP clients, enabling features like document mentions, file browsing, or any scenario where you need to fetch information from your server.