Loading

Adding MCP servers to Claude Code

Lesson 607 min
Loading

Claude Code has an MCP client built right into it, which means you can connect MCP servers to dramatically expand what Claude can do. This opens up some really powerful possibilities for customizing your development workflow.

How MCP Extends Claude

The Model Context Protocol allows Claude Code to connect to external services and tools through MCP servers. Instead of being limited to Claude's built-in capabilities, you can add custom functionality by connecting servers that provide specific tools, resources, or integrations.

The MCP client inside Claude Code connects to two separate MCP servers, each reaching its own outside service.

Each MCP server can expose different types of functionality to Claude through three main components: Tools (for taking actions), Prompts (for templates), and Resources (for accessing data).

Setting Up an MCP Server

Adding an MCP server to Claude Code is straightforward. You use the command line to register your server:

bash
claude mcp add [server-name] [command-to-start-server]

For example, if you have a document processing server that starts with uv run main.py, you'd run:

bash
claude mcp add documents uv run main.py

Once registered, Claude Code will automatically connect to your server when it starts up.

Example: Document Processing

A practical example is creating a tool that lets Claude read PDF and Word documents. By building an MCP server with a "document_path_to_markdown" tool, you can ask Claude to convert document contents to markdown format.

Claude Code contains the MCP client, which calls the document_path_to_markdown tool we just authored on our MCP server.

When you ask Claude to "Convert the tests/fixtures/mcp_docs.docx file to markdown", it will automatically use your custom tool to read the document and return the converted content.

Terminal markdown output: table of user-controlled Prompts, application-controlled Resources, model-controlled Tools.

The MCP ecosystem includes servers for many common development tools and services:

Table of six popular MCP servers and the functionality each adds to Claude, listed below.

  • sentry-mcp - Automatically discover and fix bugs logged in Sentry
  • playwright-mcp - Gives Claude browser automation capabilities for testing and troubleshooting
  • figma-context-mcp - Exposes Figma designs to Claude
  • mcp-atlassian - Allows Claude to access Confluence and Jira
  • firecrawl-mcp-server - Adds web scraping capabilities to Claude
  • slack-mcp - Allows Claude to post messages or reply to specific threads

Building Your Development Workflow

The real power comes from combining multiple MCP servers that match your specific development process. You might set up:

  • A Sentry server to fetch production error details
  • A Jira server to read ticket requirements
  • A Slack server to notify your team when work is complete
  • Custom servers for your internal tools and APIs

This creates a development environment where Claude can seamlessly work with all the tools and services you already use, making it a much more powerful coding assistant tailored to your specific workflow.