Loading
Loading

Extended thinking is Claude's advanced reasoning feature that gives the model time to work through complex problems before generating a final response. Think of it as Claude's "scratch paper" - you can see the reasoning process that leads to the answer, which helps with transparency and often results in better quality responses.

How Extended Thinking Works

When extended thinking is enabled, Claude's response changes from a simple text block to a structured response containing two parts:

Our server sends "Write a short guide on recursion" and Claude's assistant message has a thinking block then a text block.

With thinking enabled, you get both the reasoning process and the final answer:

Assistant message JSON: a thinking block with a highlighted signature token, then a text block "A Guide to Recursion".

The key benefits include:

  • Better reasoning capabilities for complex tasks
  • Increased accuracy on difficult problems
  • Transparency into Claude's thought process

However, there are important trade-offs:

  • Higher costs (you pay for thinking tokens)
  • Increased latency (thinking takes time)
  • More complex response handling in your code

When to Use Extended Thinking

The decision is straightforward: use your prompt evaluations. Run your prompts without thinking first, and if the accuracy isn't meeting your requirements after you've already optimized your prompt, then consider enabling extended thinking. It's a tool for when standard prompting isn't quite getting you there.

Response Structure and Security

Extended thinking responses include a special signature system for security:

Assistant message JSON: a thinking block with a highlighted signature token, then a text block "A Guide to Recursion".

The signature is a cryptographic token that ensures you haven't modified the thinking text. This prevents developers from tampering with Claude's reasoning process, which could potentially lead the model in unsafe directions.

Redacted Thinking

Sometimes you'll receive a redacted thinking block instead of readable reasoning text.

This happens when Claude's thinking process gets flagged by internal safety systems. The redacted content contains the actual thinking in encrypted form, allowing you to pass the complete message back to Claude in future conversations without losing context.

Implementation

To enable extended thinking in your code, you need to add two parameters to your chat function:

python
def chat(
    messages,
    system=None,
    temperature=1.0,
    stop_sequences=[],
    tools=None,
    thinking=False,
    thinking_budget=1024
):

The thinking budget — budget_tokens in the request — sets the maximum tokens Claude can use for reasoning. The minimum budget_tokens value is 1024, and your max_tokens parameter must be greater than budget_tokens.

Add the thinking parameter to your API request — an object with type set to "enabled" and a budget_tokens value — and raise max_tokens so it's greater than budget_tokens:

python
if thinking:
    params["max_tokens"] = thinking_budget + 1000
    params["thinking"] = {
        "type": "enabled",
        "budget_tokens": thinking_budget
    }

Then call your chat function with thinking enabled:

python
chat(messages, thinking=True)

Testing Redacted Responses

For testing purposes, you can force Claude to return a redacted thinking block by sending a special trigger string. This helps ensure your application handles redacted responses gracefully without crashing.

Extended thinking is a powerful feature when you need Claude to tackle complex reasoning tasks, but use it judiciously given the cost and latency implications. Start with standard prompting, optimize thoroughly, then add thinking when you need that extra reasoning capability.