Loading
Loading

When you combine tool use with streaming in Claude, you get real-time updates as the AI generates tool arguments. This creates a more responsive user experience, but there are some important details to understand about how it works behind the scenes.

Basic Tool Streaming

With streaming enabled, Claude sends back different types of events as it processes your request. You're already familiar with events like ContentBlockDelta for regular text generation. For tool use, you'll also need to handle a new event type called InputJsonEvent.

Claude's streaming events in order, MessageStart to MessageStop, with the ContentBlockDelta events holding the text.

Each InputJsonEvent contains two key properties:

  • partial_json - A chunk of JSON representing part of the tool arguments
  • snapshot - The cumulative JSON built up from all chunks received so far

Here's how you handle these events in your streaming pipeline:

python
for chunk in stream:
    if chunk.type == "input_json":
        # Process the partial JSON chunk
        print(chunk.partial_json)
        # Or use the complete snapshot so far
        current_args = chunk.snapshot

With streaming turned on, three InputJsonEvent replies whose partial_json chunks build the snapshot title "Vector Storage".

How JSON Validation Works

Here's where things get interesting. The Anthropic API doesn't immediately send you every chunk as Claude generates it. Instead, it buffers chunks and validates them first.

Our server sends save_article_schema and a user message; the Anthropic API shows chunks "abstract", "This paper" and "pre".

The API waits for complete top-level key-value pairs before sending anything. For example, if your tool expects this structure:

json
{
  "abstract": "This paper presents a novel...",
  "meta": {
    "word_count": 847,
    "review": "This paper introduces QuanNet..."
  }
}

The API will:

  1. Wait until the entire abstract value is complete
  2. Validate that key-value pair against your schema
  3. Send all the buffered chunks for abstract at once
  4. Repeat the process for the meta object

Four buffered chunks join into one "abstract" key and value, which the Anthropic API checks against save_article_schema.

This validation process explains why you see delays followed by bursts of text, even with streaming enabled. The chunks are being held back until a complete, valid top-level key-value pair is ready.

The API buffers four chunks until the top level "abstract" key-value pair is valid, then sends all four to our server.

Fine-Grained Tool Calling

If you need faster, more granular streaming - perhaps to show users immediate updates or start processing partial results quickly - you can enable fine-grained tool calling.

Diagram of the Anthropic API sending groups of partial JSON chunks to the server, each group ending mid value, not at a key.

Fine-grained tool calling does one main thing: it disables JSON validation on the API side. This means:

  • You get chunks as soon as Claude generates them
  • No buffering delays between top-level keys
  • More traditional streaming behavior
  • Critical: JSON validation is disabled - your code must handle invalid JSON

Enable it by setting eager_input_streaming to True on the tool:

python
run_conversation(
    messages, 
    tools=[{**save_article_schema, "eager_input_streaming": True}]
)

With fine-grained tool calling, you might receive a word_count value much earlier in the stream, without waiting for the entire meta object to be completed.

Handling Invalid JSON

When using fine-grained tool calling, Claude might generate invalid JSON like "word_count": undefined instead of a proper number. Your application needs to handle these cases gracefully:

python
try:
    parsed_args = json.loads(chunk.snapshot)
except json.JSONDecodeError:
    # Handle invalid JSON appropriately
    print("Received invalid JSON, continuing...")

Without fine-grained tool calling, the API's validation would catch this error and potentially wrap problematic values in strings, which might not match your expected schema.

When to Use Fine-Grained Tool Calling

Consider enabling fine-grained tool calling when:

  • You need to show users real-time progress on tool argument generation
  • You want to start processing partial tool results as quickly as possible
  • The buffering delays negatively impact your user experience
  • You're comfortable implementing robust JSON error handling

For most applications, the default behavior with validation is perfectly adequate. But when you need that extra responsiveness, fine-grained tool calling gives you the control to get chunks as fast as Claude can generate them.