Loading
Loading

Building a custom prompt evaluation workflow starts with creating a solid prompt and then generating test data to see how well it performs. Let's walk through setting up an evaluation system for a prompt that helps users write AWS-specific code.

Setting Up the Goal

Our prompt needs to assist users in writing three specific types of output for AWS use cases:

  • Python code
  • JSON configuration files
  • Regular expressions

The key requirement is that when a user requests help with a task, we return clean output in one of these formats without any extra explanations, headers, or footers.

The goal, input and output for the AWS code prompt, and the prompt labeled Prompt v1, which is shown in the code below.

Here's our starting prompt (version 1):

python
prompt = f"""
Please provide a solution to the following task:
{task}
"""

Creating an Evaluation Dataset

An evaluation dataset contains inputs that we'll feed into our prompt. For each combination of prompt and input, we'll run the prompt and analyze the results.

Our dataset will be an array of JSON objects, where each object contains a "task" property describing what we want Claude to accomplish. We can either create this dataset by hand or generate it automatically using Claude.

JSON array of task objects, such as "Create a Python function to extract the AWS account ID from an ARN", then many more.

Since we're generating test data, this is a perfect opportunity to use a faster model like Haiku instead of the full Claude model.

Generating Test Data with Code

Let's create a function that automatically generates our test dataset. First, we'll need our helper functions for working with Claude:

python
def add_user_message(messages, text):
    user_message = {"role": "user", "content": text}
    messages.append(user_message)

def add_assistant_message(messages, text):
    assistant_message = {"role": "assistant", "content": text}
    messages.append(assistant_message)

def chat(messages, system=None, temperature=1.0, stop_sequences=[]):
    params = {
        "model": model,
        "max_tokens": 1000,
        "messages": messages,
        "temperature": temperature
    }
    if system:
        params["system"] = system
    if stop_sequences:
        params["stop_sequences"] = stop_sequences
    
    response = client.messages.create(**params)
    return response.content[0].text

Now we'll create our dataset generation function:

python
def generate_dataset():
    prompt = """
Generate an evaluation dataset for a prompt evaluation. The dataset will be used to evaluate prompts that generate Python, JSON, or Regex specifically for AWS-related tasks. Generate an array of JSON objects, each representing task that requires Python, JSON, or a Regex to complete.

Example output:
```json
[
  {
    "task": "Description of task",
  },
  ...additional
]
```

* Focus on tasks that can be solved by writing a single Python function, a single JSON object, or a single regex
* Focus on tasks that do not require writing much code

Please generate 3 objects.
"""

To properly parse the JSON response, we'll use prefilling and stop sequences:

python
    messages = []
    add_user_message(messages, prompt)
    add_assistant_message(messages, "```json")
    text = chat(messages, stop_sequences=["```"])
    return json.loads(text)

Testing the Dataset Generation

Let's run our function and see what kind of test cases we get:

python
dataset = generate_dataset()
print(dataset)

This should return three different test cases covering our target outputs - Python functions, JSON configurations, and regular expressions for AWS-specific tasks.

Saving the Dataset

Once we have our dataset, we'll save it to a file so we can easily load it later during evaluation:

python
with open('dataset.json', 'w') as f:
    json.dump(dataset, f, indent=2)

This creates a dataset.json file in the same directory as your notebook, containing your list of tasks ready for prompt evaluation.

With this foundation in place, you now have a systematic way to generate test data for evaluating how well your prompts perform across different types of AWS-related coding tasks.