Loading

When working with Claude's tool functionality, you'll encounter a new type of response structure that's different from the simple text responses you've seen before. Instead of just getting back a single text block, Claude can now return multi-block messages that contain both text and tool usage information.

Making Tool-Enabled API Calls

To enable Claude to use tools, you need to include a tools parameter in your API call. Here's how to structure the request:

python
messages = []
messages.append({
    "role": "user",
    "content": "What is the exact time, formatted as HH:MM:SS?"
})

response = client.messages.create(
    model=model,
    max_tokens=1000,
    messages=messages,
    tools=[get_current_datetime_schema],
)

The tools parameter takes a list of JSON schemas that describe the available functions Claude can call.

Understanding Multi-Block Messages

When Claude decides to use a tool, it returns an assistant message with multiple blocks in the content list. This is a significant change from the simple text-only responses you've worked with before.

A multi-block message typically contains:

  • Text Block - Human-readable text explaining what Claude is doing (like "I can help you find out the current time. Let me find that information for you")
  • ToolUse Block - Instructions for your code about which tool to call and what parameters to use

The ToolUse block includes:

  • An ID for tracking the tool call
  • The name of the function to call (like "get_current_datetime")
  • Input parameters formatted as a dictionary
  • The type designation "tool_use"

Managing Conversation History with Multi-Block Messages

Remember that Claude doesn't store conversation history - you need to manage it manually. When working with tool responses, you must preserve the entire content structure, including all blocks.

Here's how to properly append a multi-block assistant message to your conversation history:

messages.append({
    "role": "assistant",
    "content": response.content
})

This preserves both the text block and the tool use block, which is crucial for maintaining the conversation context when you make subsequent API calls.

The Complete Tool Usage Flow

The tool usage process follows this pattern:

  1. Send user message with tool schema to Claude
  2. Receive assistant message with text block and tool use block
  3. Extract tool information and execute the actual function
  4. Send tool result back to Claude along with complete conversation history
  5. Receive final response from Claude

Each step requires careful handling of the message structure to ensure Claude has the full context it needs to provide accurate responses.

Updating Helper Functions

If you've been using helper functions like add_user_message() and add_assistant_message(), you'll need to update them to handle multi-block content. The current versions likely only support single text blocks, but now they need to accommodate the more complex content structures that include tool use blocks.

This multi-block message handling is essential for building robust applications that can seamlessly integrate Claude's tool capabilities while maintaining proper conversation flow.