Claude's vision capabilities let you include images in your messages and ask Claude to analyze them in countless ways. You can ask Claude to describe what's in an image, compare multiple images, count objects, or perform complex visual analysis tasks.
Image Handling Basics

There are several important limitations to keep in mind when working with images:
- Up to 600 images across all messages in a single request (100 for models with a 200k-token context window)
- Max size of 10MB per image, measured after base64 encoding
- When sending one image: max height/width of 8000px
- When sending multiple images: max height/width of 2000px
- Images can be included as base64 encoding or a URL to the image
- Each image counts as tokens based on its dimensions:
tokens = ⌈width / 28⌉ × ⌈height / 28⌉
To send an image to Claude, you include an image block in your user message alongside text blocks. Here's the structure:
import base64
with open("image.png", "rb") as f:
image_bytes = base64.standard_b64encode(f.read()).decode("utf-8")
add_user_message(messages, [
# Image Block
{
"type": "image",
"source": {
"type": "base64",
"media_type": "image/png",
"data": image_bytes,
}
},
# Text Block
{
"type": "text",
"text": "What do you see in this image?"
}
])Message Flow

The conversation works just like text-only interactions. Your server sends a user message containing both image and text blocks to Claude, and Claude responds with a text block containing its analysis.
Prompting Techniques

The key to getting good results with images is applying the same prompting engineering techniques you'd use with text. Simple prompts often lead to poor results. For example, asking "How many marbles are in this image?" might return an incorrect count.
You can dramatically improve Claude's accuracy by:
- Providing detailed guidelines and analysis steps
- Using one-shot or multi-shot examples
- Breaking down complex tasks into smaller steps
Step-by-Step Analysis

Instead of a simple question, provide Claude with a methodology:
Analyze this image of marbles and determine the exact count using this methodology:
1. Begin by identifying each unique marble one at a time. Assign each a number as you identify it.
2. Verify your result by counting with a different method. Start from the bottom-left corner and work row by row, from left to right.
What is the exact, verified number of marbles in this image?One-Shot Examples

You can also improve accuracy by providing examples within your message. Include an image with a known count, state the correct answer, then ask about your target image. This gives Claude a reference point for the type of analysis you want.
Real-World Example: Fire Risk Assessment

Here's a practical application: automating fire risk assessments for home insurance. Instead of sending inspectors to every property, insurance companies can use satellite imagery and Claude's analysis.
The system analyzes satellite images to identify:
- Dense, close-packed trees near the residence
- Difficult access routes for emergency services
- Branches overhanging the residence
Rather than a simple prompt like "provide a fire risk score," a well-structured prompt breaks down the analysis into specific steps:
Analyze the attached satellite image of a property with these specific steps:
1. Residence identification: Locate the primary residence on the property by looking for:
- The largest roofed structure
- Typical residential features (driveway connection, regular geometry)
- Distinction from other structures (garages, sheds, pools)
2. Tree overhang analysis: Examine all trees near the primary residence:
- Identify any trees whose canopy extends directly over any portion of the roof
- Estimate the percentage of roof covered by overhanging branches (0-25%, 25-50%, 50-75%, 75%+)
- Note particularly dense areas of overhang
3. Fire risk assessment: For any overhanging trees, evaluate:
- Potential wildfire vulnerability (ember catch points, continuous fuel paths to structure)
- Proximity to chimneys, vents, or other roof openings if visible
- Areas where branches create a "bridge" between wildland vegetation and the structure
4. Defensible space identification: Assess the property's overall vegetative structure:
- Identify if trees connect to form a continuous canopy over or near the home
- Note any obvious fuel ladders (vegetation that can carry fire from ground to tree to roof)
5. Fire risk rating: Based on your analysis, assign a Fire Risk Rating from 1-4:
- Rating 1 (Low Risk): No tree branches overhanging the roof, good defensible space around the home
- Rating 2 (Moderate Risk): Minimal overhang (<25% of roof), some separation between tree canopies
- Rating 3 (High Risk): Significant overhang (25-50% of roof), connected tree canopies, multiple vulnerability points
- Rating 4 (Severe Risk): Extensive overhang (>50% of roof), dense vegetation against structure
For each item above (1-5), write one sentence summarizing your findings, with your final response being the numerical rating.This detailed prompt guides Claude through a systematic analysis, resulting in much more accurate and useful assessments than a simple request would provide.
Remember: the same prompting techniques that work for text apply to images. Invest time in crafting detailed, structured prompts rather than relying on simple questions if you want reliable results.