Loading
Loading

Now that we have our MCP server working, it's time to build the client side. The client is what allows our application to communicate with the MCP server and access its functionality.

Understanding the Client Architecture

In most real-world projects, you'll either implement an MCP client OR an MCP server - not both. We're building both in this project just so you can see how they work together.

Our server contains the MCP client, which communicates both ways with a separate MCP server.

The MCP client consists of two main components:

  • MCP Client - A custom class we create to make using the session easier
  • Client Session - The actual connection to the server (part of the MCP Python SDK)

In mcp_client.py, the MCP Client connects to the Client Session, which connects to the separate MCP server.

The client session requires proper resource cleanup when we're done with it. That's why we wrap it in our custom MCP Client class - to handle all that cleanup automatically.

How the Client Fits Into Our Application

Remember our application flow? Our CLI code needs to do two main things with the MCP server:

Sequence diagram of the two steps below: the MCP client sends ListToolsRequest then CallToolRequest and gets each result.

  1. Get a list of available tools to send to Claude
  2. Execute tools when Claude requests them

The MCP client provides these capabilities through simple method calls that our application code can use.

Implementing the Core Methods

We need to implement two key methods in our client: list_tools() and call_tool().

List Tools Method

This method gets all available tools from the server:

python
async def list_tools(self) -> list[types.Tool]:
    result = await self.session().list_tools()
    return result.tools

It's straightforward - we access our session (the connection to the server), call the built-in list_tools() function, and return the tools from the result.

Call Tool Method

This method executes a specific tool on the server:

python
async def call_tool(
    self, tool_name: str, tool_input: dict
) -> types.CallToolResult | None:
    return await self.session().call_tool(tool_name, tool_input)

We pass the tool name and input parameters (provided by Claude) to the server and return the result.

Testing the Client

To test our implementation, we can run the client directly. The file includes a simple testing harness at the bottom. Have it call one of our new methods and print the result:

python
async with MCPClient(
    command="uv", args=["run", "mcp_server.py"]
) as client:
    result = await client.list_tools()
    print(result)

When we run this test, we should see our tool definitions printed out, including the read_doc_contents and edit_document tools we created earlier.

Putting It All Together

Now that our client can list tools and call them, we can test the complete flow. When we run our main application and ask Claude about a document:

  1. Our code uses the client to get available tools
  2. These tools are sent to Claude along with the user's question
  3. Claude decides to use the read_doc_contents tool
  4. Our code uses the client to execute that tool
  5. The result is sent back to Claude, who then responds to the user

For example, asking "What is the contents of the report.pdf document?" will trigger Claude to use our document reading tool, and we'll get back information about the 20m condenser tower document we set up in our server.

The client acts as the bridge between our application logic and the MCP server, making it easy to access server functionality without worrying about the underlying connection details.