Loading
Loading

Building a conversation system with tools requires implementing a loop that keeps calling Claude until it stops requesting tool usage. When Claude no longer asks for tools, that signals it has a final response ready for the user.

Detecting Tool Requests

The key to knowing whether Claude wants to use a tool lies in the stop_reason field of the response message. When Claude decides it needs to call a tool, this field gets set to "tool_use". This gives us a clean way to check if we need to continue the conversation loop:

python
if response.stop_reason != "tool_use":
    break  # Claude is done, no more tools needed

The Conversation Loop

The main conversation function follows a simple pattern:

python
def run_conversation(messages):
    while True:
        response = chat(messages, tools=[get_current_datetime_schema])
        add_assistant_message(messages, response)
        print(text_from_message(response))
        
        if response.stop_reason != "tool_use":
            break
            
        tool_results = run_tools(response)
        add_user_message(messages, tool_results)
    
    return messages

This loop continues until Claude provides a final answer without requesting any tools.

Handling Multiple Tool Calls

Claude can request multiple tools in a single response. The message content contains a list of blocks, and we need to process each tool use block separately:

message.content holds a TextBlock and ToolUseBlocks for "10 + 10" and "30 + 30", each run and returned as a ToolResultBlock.

The run_tools function handles this by filtering for tool use blocks and processing each one:

python
def run_tools(message):
    tool_requests = [
        block for block in message.content if block.type == "tool_use"
    ]
    tool_result_blocks = []
    
    for tool_request in tool_requests:
        # Process each tool request...

Tool Result Blocks

Each tool use block must be answered with a corresponding tool result block. The connection between them is maintained through matching IDs:

Notebook cell where run_tools calls get_current_datetime when the tool name matches, then builds a tool result block.

The tool result block structure includes:

python
tool_result_block = {
    "type": "tool_result",
    "tool_use_id": tool_request.id,
    "content": json.dumps(tool_output),
    "is_error": False
}

Error Handling

Robust tool execution requires handling potential errors. When a tool fails, we still need to provide a result block to Claude:

python
try:
    tool_output = run_tool(tool_request.name, tool_request.input)
    tool_result_block = {
        "type": "tool_result",
        "tool_use_id": tool_request.id,
        "content": json.dumps(tool_output),
        "is_error": False
    }
except Exception as e:
    tool_result_block = {
        "type": "tool_result", 
        "tool_use_id": tool_request.id,
        "content": f"Error: {e}",
        "is_error": True
    }

Scalable Tool Routing

To support multiple tools, create a routing function that maps tool names to their implementations:

python
def run_tool(tool_name, tool_input):
    if tool_name == "get_current_datetime":
        return get_current_datetime(**tool_input)
    elif tool_name == "another_tool":
        return another_tool(**tool_input)
    # Add more tools as needed

This approach makes it easy to add new tools without modifying the core conversation logic.

Complete Workflow

The complete multi-turn conversation works like this:

  • Send user message to Claude with available tools
  • Claude responds with text and/or tool requests
  • Execute all requested tools and create result blocks
  • Send tool results back as a user message
  • Repeat until Claude provides a final answer

This creates a seamless experience where Claude can use multiple tools across several turns to fully answer complex user requests. The conversation history maintains the complete context, allowing Claude to build upon previous tool results to provide comprehensive responses.