Loading
Loading

Download report.zip from the Downloads section at the end of this lesson, unzip it, and put report.md in the same folder as your code. The notebooks for this course aren't available here.

Now that we understand the RAG flow conceptually, let's implement it step by step. We'll walk through a complete example that demonstrates how to chunk text, generate embeddings, store them in a vector database, and perform similarity searches.

The Five-Step RAG Implementation

Our implementation follows the same five steps we discussed previously:

  1. Chunk the text by section
  2. Generate embeddings for each chunk
  3. Create a vector store and add each embedding to it
  4. Generate an embedding for the user's question
  5. Search the store to find the most relevant chunks

The user query embedded as "0.1, 0.89" goes to the vector database, which returns the "closest" vector, "0.295, 0.955".

This diagram shows how we transform user queries into embeddings and search our vector database to find the most relevant content.

Step 1: Chunking the Text

First, we load our document and split it into manageable sections:

python
with open("./report.md", "r") as f:
    text = f.read()

chunks = chunk_by_section(text)
chunks[2]  # Test to see the table of contents

We use the same chunk_by_section function from earlier to split our document into logical sections.

Step 2: Generate Embeddings

Next, we create embeddings for all our chunks at once:

python
embeddings = generate_embedding(chunks)

The embedding function has been updated to handle both single strings and lists of strings, making it more efficient for batch processing.

Step 3: Store in Vector Database

Now we create our vector store and populate it with embeddings and their associated text:

python
store = VectorIndex()

for embedding, chunk in zip(embeddings, chunks):
    store.add_vector(embedding, {"content": chunk})

Notice that we store both the embedding and the original text content. This is crucial because when we search later, we need to return the actual text, not just the numerical embedding values.

Why Store the Original Text?

When we query our vector database, getting back just the embedding numbers isn't useful. We need the actual text that was used to generate those embeddings. That's why we include the original chunk text (or at least a reference to it) alongside each embedding in our database.

Step 4: Process User Queries

When a user asks a question, we generate an embedding for their query:

python
user_embedding = generate_embedding("What did the software engineering dept do last year?")

Step 5: Find Relevant Content

Finally, we search our vector store to find the most similar chunks:

python
results = store.search(user_embedding, 2)

for doc, distance in results:
    print(distance, "\n", doc["content"][0:200], "\n")

This search returns the two most relevant chunks along with their similarity scores (cosine distances).

Notebook where step 3 adds each embedding and its chunk to the vector store, shown above; steps 4 and 5 are still comments.

The search results show us which sections of our document are most relevant to the user's question, along with similarity scores.

Understanding the Results

When we run our example query about the software engineering department, we get back:

  • Section 2: Software Engineering with a distance of 0.71 (closest match)
  • Methodology section with a distance of 0.72 (second closest)

Lower distance values indicate higher similarity, so Section 2 is the most relevant to our query.

What's Next?

This implementation works well for basic cases, but there are scenarios where it doesn't perform as expected. In the next sections, we'll explore improvements to make our RAG system more robust and accurate.

The key takeaway is that RAG is fundamentally about converting text to numbers (embeddings), storing those numbers efficiently, and then using mathematical similarity to find relevant content when users ask questions.

Downloads

  • Sample report (report.zip)

    Contains report.md, the fictional report this section searches.

    Download