Loading

Introducing Retrieval Augmented Generation

Lesson 325 min
Loading

Retrieval Augmented Generation (RAG) is a technique that helps you work with large documents that are too big to fit into a single prompt. Instead of cramming everything into one massive prompt, RAG breaks documents into chunks and only includes the most relevant pieces when answering questions.

The Problem with Large Documents

Imagine you have an 800-page financial document and want to ask Claude specific questions about it, like "What risk factors does this company have?" You need to get the relevant information from the document to Claude somehow, but there are limits to how much text you can include in a prompt.

The document is private, so Claude has no idea what it contains, with sections such as Executive Summary and Risk Factors.

Option 1: Include Everything in the Prompt

The first approach is straightforward - extract all text from the document and stuff it into your prompt along with the user's question. Your prompt might look like this:

Answer the user's question about the financial document.

<user_question>
{user_question}
</user_question>

<financial_document>
{financial_document}
</financial_document>

The whole financial report fed into the prompt above, headed "Possibly not the best solution", with limitations listed below.

This approach has serious limitations:

  • There's a hard limit on prompt length - your document might be too long
  • Claude becomes less effective with very long prompts
  • Larger prompts cost more to process
  • Larger prompts take longer to process

Option 2: Break Documents into Chunks

RAG takes a smarter approach. First, you break the document into smaller chunks during a preprocessing step. Then, when a user asks a question, you find the chunks most relevant to their question and only include those in your prompt.

Financial report split into six chunks of text, such as Strategy Outlook, Balance Sheet and Auditor's Report.

Here's how it works: if someone asks "What risks does this company face?" you'd search through your chunks, find the "Risk Factors" section, and include just that relevant chunk in your prompt.

Six chunks such as Strategy Outlook, Balance Sheet and Market Data, with the user's question and a chunk fed into the prompt.

Benefits of RAG

  • Claude can focus on only the most relevant content
  • Scales up to very large documents
  • Works with multiple documents
  • Smaller prompts cost less and run faster

Challenges with RAG

  • Requires a preprocessing step to chunk documents
  • Need a search mechanism to find "relevant" chunks
  • Included chunks might not contain all the context Claude needs
  • Many ways to chunk text - which approach is best?

For example, you could split documents into equal-sized portions, or you could create chunks based on document structure like headers and sections. Each approach has trade-offs you'll need to evaluate for your specific use case.

When to Use RAG

RAG involves many technical decisions and requires more work than simply including everything in a prompt. You'll need to analyze whether the benefits outweigh the complexity for your particular application. It's especially valuable when working with very large documents, multiple documents, or when you need to optimize for cost and performance.

The key insight is that RAG trades simplicity for scalability and efficiency. While it requires more upfront work to implement properly, it enables you to work with document collections that would be impossible to handle with simple prompt stuffing.