Loading
Loading

Making your first request to the Anthropic API is straightforward once you understand the basic setup and structure. This guide walks through the essential steps to get Claude responding to your prompts using Python.

Setting Up Your Environment

Before making any API calls, you need to install the required packages and configure your API key securely.

First, install the necessary dependencies in your Jupyter notebook:

bash
%pip install "anthropic<1" python-dotenv

Next, create a .env file in the same directory as your notebook to store your API key securely:

bash
ANTHROPIC_API_KEY="your-api-key-here"

This approach keeps your API key out of your code and prevents accidentally committing it to version control. Always add .env to your .gitignore file.

Load the environment variables and create your API client:

python
from dotenv import load_dotenv
load_dotenv()

from anthropic import Anthropic

client = Anthropic()
model = "claude-haiku-4-5"

Keep this model and package version for the whole course. Newer ones reject settings that later lessons teach, such as temperature and prefilled assistant messages.

The Create Function

The core of making API requests is the client.messages.create() function. This function requires three key parameters:

The client.messages.create call with callouts labeling its three parameters, model, max_tokens and messages, listed below.

  • model - The name of the Claude model you want to use
  • max_tokens - A safety limit on response length (not a target)
  • messages - The conversation history you're sending to Claude

The max_tokens parameter acts as a safety mechanism. If you set it to 1000, Claude will stop generating after 1000 tokens even if it has more to say. Claude doesn't try to reach this limit - it just writes what it thinks is appropriate and stops if it hits the maximum.

Understanding Messages

Messages represent the conversation between you and Claude, similar to a chat application. There are two types of messages:

Chat window where the user message asks "What is quantum computing?" and the assistant message is the AI reply defining it.

  • User messages - Content you want to send to Claude (written by humans)
  • Assistant messages - Responses that Claude has generated

Each message is a dictionary with a role (either "user" or "assistant") and content (the actual text).

Making Your First Request

Here's a complete example of making a request to Claude:

python
message = client.messages.create(
    model=model,
    max_tokens=1000,
    messages=[
        {
            "role": "user",
            "content": "What is quantum computing? Answer in one sentence"
        }
    ]
)

When you run this code, Claude will process your request and return a response object containing the generated text along with metadata about the request.

Extracting the Response

The response object contains a lot of information, but you usually just want the generated text. Access it using:

python
message.content[0].text

This gives you clean, readable output like: "Quantum computing is a type of computation that leverages quantum mechanics principles like superposition and entanglement to process information using quantum bits (qubits), potentially solving certain complex problems exponentially faster than classical computers."

With these basics in place, you can start experimenting with different prompts and building more complex interactions with Claude.