Loading
Loading

When working with the Anthropic API and Claude, there's a crucial concept you need to understand: Claude doesn't store any of your conversation history. Each request you make is completely independent, with no memory of previous exchanges.

Chat window: a user asks "What's quantum computing? Answer in one sentence." then "Write another sentence", each answered.

This means if you want to have a multi-turn conversation where Claude remembers context from earlier messages, you need to handle the conversation state yourself.

The Problem with Stateless Conversations

Let's say you ask Claude "What is quantum computing?" and get a good response. Then you follow up with "Write another sentence" - Claude has no idea what you're referring to. It will write a sentence about something completely random because it has no memory of the quantum computing discussion.

The Anthropic API and Claude do not store any messages, so to have a "conversation" you need the two things listed below.

How Multi-Turn Conversations Work

To maintain conversation context, you need to do two things:

  • Manually maintain a list of all messages in your code
  • Send the complete message history with every request

A user message goes to Claude, whose assistant reply starting "Quantum computing is a method" joins the message list.

Here's the flow that actually works:

  1. Send your initial user message to Claude
  2. Take Claude's response and add it to your message list as an assistant message
  3. Add your follow-up question as another user message
  4. Send the entire conversation history to Claude

Messages in request: the user question, Claude's assistant reply and the follow-up user message all go to Claude at once.

Building Helper Functions

To make conversation management easier, you can create three helper functions:

python
def add_user_message(messages, text):
    user_message = {"role": "user", "content": text}
    messages.append(user_message)

def add_assistant_message(messages, text):
    assistant_message = {"role": "assistant", "content": text}
    messages.append(assistant_message)

def chat(messages):
    message = client.messages.create(
        model=model,
        max_tokens=1000,
        messages=messages,
    )
    return message.content[0].text

Putting It All Together

Here's how you use these functions to maintain a conversation:

python
# Start with an empty message list
messages = []

# Add the initial user question
add_user_message(messages, "Define quantum computing in one sentence")

# Get Claude's response
answer = chat(messages)

# Add Claude's response to the conversation history
add_assistant_message(messages, answer)

# Add a follow-up question
add_user_message(messages, "Write another sentence")

# Get the follow-up response with full context
final_answer = chat(messages)

Now Claude will understand that "Write another sentence" refers to expanding on the quantum computing definition, because you've provided the complete conversation context.

These helper functions will be useful throughout your work with Claude, making it much easier to build applications that can maintain meaningful conversations over multiple exchanges.