Loading

Multi-turn conversations with tools

Lesson 2610 min
Loading

When building applications with multiple tools, you need to handle scenarios where Claude might need to call several tools in sequence to answer a single user question. For example, if a user asks "What day is 103 days from today?", Claude needs to first get the current date, then add 103 days to it.

Four messages between our server and Claude, with the full message history omitted for clarity, described below.

This creates a multi-turn conversation pattern where Claude makes multiple tool requests before providing a final answer. Your application needs to handle this automatically.

The Multi-Turn Tool Pattern

Here's what happens behind the scenes when Claude needs multiple tools:

  1. User asks: "What day is 103 days from today?"
  2. Claude responds with a tool use block requesting get_current_datetime
  3. Your server calls the function and returns the result
  4. Claude realizes it needs more information and requests add_duration_to_datetime
  5. Your server calls that function and returns the result
  6. Claude now has enough information to provide the final answer

Diagram of the steps above as five messages between your server and Claude, using ToolUse and ToolResult blocks.

Building a Conversation Loop

To handle this pattern, you need a conversation loop that continues until Claude stops requesting tools:

python
def run_conversation(messages):
    while True:
        response = chat(messages)

        add_assistant_message(messages, response)

        # Pseudo code
        if response isn't asking for a tool:
            break

        tool_result_blocks = run_tools(response)
        add_user_message(messages, tool_result_blocks)
        
    return messages

The loop in the code above: if Claude isn't asking for a tool we have the final answer, otherwise run the tool and repeat.

Refactoring Helper Functions

Before implementing the conversation loop, you need to update your helper functions to handle multiple message blocks properly.

Updating Message Handlers

Your add_user_message and add_assistant_message functions currently assume you're always working with plain text. Update them to handle full message objects:

python
from anthropic.types import Message

def add_user_message(messages, message):
    user_message = {
        "role": "user",
        "content": message.content if isinstance(message, Message) else message
    }
    messages.append(user_message)

def add_assistant_message(messages, message):
    assistant_message = {
        "role": "assistant",
        "content": message.content if isinstance(message, Message) else message
    }
    messages.append(assistant_message)

This allows you to pass in either a string, a list of blocks, or a complete message object.

Updating the Chat Function

Modify your chat function to accept a list of tools and return the full message instead of just text:

python
def chat(messages, system=None, temperature=1.0, stop_sequences=[], tools=None):
    params = {
        "model": model,
        "max_tokens": 1000,
        "messages": messages,
        "temperature": temperature,
        "stop_sequences": stop_sequences,
    }
    
    if tools:
        params["tools"] = tools
        
    if system:
        params["system"] = system
        
    message = client.messages.create(**params)
    return message

Extracting Text from Messages

Since you're now returning full message objects, create a helper to extract text when needed:

python
def text_from_message(message):
    return "\n".join(
        [block.text for block in message.content if block.type == "text"]
    )

This function finds all text blocks in a message and joins them together, which is useful when you need to display the final response to users.

Key Improvements

These refactoring steps prepare your code for robust tool handling:

  • Flexible message handling - Your helper functions can now work with different message formats
  • Tool support in chat - The chat function can receive and pass through tool schemas
  • Full message returns - You get complete message objects instead of just text, preserving all blocks
  • Text extraction utility - Easy way to get readable text from complex messages

With these foundations in place, you're ready to implement the conversation loop that handles multiple tool calls automatically, creating a seamless experience where Claude can use as many tools as needed to answer user questions.