Loading
Loading

Claude can read and analyze PDF files directly, making it a powerful tool for document processing. This capability works similarly to image processing, but with a few key differences in how you structure your code.

Setting Up PDF Processing

To process a PDF file with Claude, you'll use nearly identical code to what you'd use for images. The main differences are in the file type specifications and variable names for clarity.

Here's how to modify your existing image processing code for PDFs:

python
with open("earth.pdf", "rb") as f:
    file_bytes = base64.standard_b64encode(f.read()).decode("utf-8")

messages = []

add_user_message(
    messages,
    [
        {
            "type": "document",
            "source": {
                "type": "base64",
                "media_type": "application/pdf",
                "data": file_bytes,
            },
        },
        {"type": "text", "text": "Summarize the document in one sentence"},
    ],
)

chat(messages)

Key Changes from Image Processing

When adapting your image processing code for PDFs, you need to update several elements:

  • Change the file extension from .png to .pdf
  • Update the variable name from image_bytes to file_bytes for clarity
  • Set the type to "document" instead of "image"
  • Change the media type to "application/pdf" instead of "image/png"

What Claude Can Extract from PDFs

Claude's PDF processing capabilities go beyond simple text extraction. It can analyze and understand:

  • Text content throughout the document
  • Images and charts embedded in the PDF
  • Tables and their data relationships
  • Document structure and formatting

This makes Claude essentially a one-stop solution for extracting any type of information from PDF documents, whether you need summaries, data analysis, or specific content extraction.

earth.pdf open over the notebook code, showing page 1 of 3 of the Wikipedia article Earth with a photo of Earth.

The example above shows Claude successfully processing a Wikipedia article about Earth that was saved as a PDF, demonstrating how it can understand and summarize complex document content in a single sentence.