Loading
Loading

We're going to build a CLI-based chatbot to better understand how MCP clients and servers work together. This hands-on project will give you practical experience with both sides of the MCP architecture.

When the setup is done, you should be able to do two things: say what the client does and what the server does, and tell whether a reply came through a tool or straight from the model.

What We're Building

Our chatbot will allow users to interact with a collection of documents through a command-line interface. The system consists of two main components:

  • An MCP client that handles user interactions
  • A custom MCP server that manages document operations

Our MCP client talks both ways with our MCP server, whose tools reach document.pdf, spreadsheet.xlsx, report.txt and spec.md.

The server will provide two essential tools: one for reading document contents and another for updating them. All documents will be stored in memory for simplicity - no database required.

Important Architecture Note

In real-world projects, you typically implement either an MCP client or an MCP server, not both. You might create:

  • An MCP server to expose your service to other developers
  • An MCP client to connect to existing MCP servers

Our server contains the MCP client, which communicates both ways with a separate MCP server.

We're building both components in this project purely for educational purposes - to understand how they communicate and work together.

Project Setup

Download cli_project.zip from the Downloads section at the end of this lesson and extract it to your preferred development directory. Open your code editor in the project folder.

The project includes a comprehensive README file with setup instructions. Follow these steps:

  1. Add your Anthropic API key to the .env file
  2. Install dependencies using either UV (recommended) or pip
  3. Run the starter application to verify everything works

Running the Application

Navigate to your project directory in the terminal. You'll see the main project files including main.py, mcp_client.py, and mcp_server.py.

To start the application, use one of these commands:

bash
# If using UV (recommended)
uv run main.py

# If using standard Python
python main.py

When the application starts successfully, you'll see a chat prompt.

Check the baseline yourself. Type a question you can verify on sight, like "what's 1+1?". Don't settle for a reply appearing: confirm the answer is actually 2. A correct reply proves your API key, dependencies, and chat loop all work.

Then type a second question, something like "what do the documents say?". Whatever comes back, it can't have come from the document tools, because you haven't built them yet. The reply is the model answering on its own. Notice which component will own that work once it exists: the server manages document operations, and the client handles your side of the conversation.

The habit behind this check: match how carefully you verify to the cost of being wrong. A broken setup here costs you every later lesson built on top of it; checking costs two questions.

A check worth keeping

The behavior to carry beyond this project: every time you add a new layer to an API project, whether a tool, a data source, or an MCP server, ask the running system one question whose answer you already know before you build the next layer. A baseline you have verified is the only baseline you can debug against.

With the basic setup complete, we're ready to start implementing MCP features and exploring how clients and servers communicate through the Model Context Protocol.

Downloads

  • Starter project (cli_project.zip)

    The chatbot project you build on for the rest of this section.

    Download
  • Completed project (cli_project_COMPLETE.zip)

    The finished version, for checking your work.

    Download