Loading
Loading

Prompt caching is a feature that speeds up Claude's responses and reduces the cost of text generation by reusing computational work from previous requests. Instead of throwing away all the processing work after each request, Claude can save and reuse it when you send similar content again.

How Claude Normally Processes Requests

To understand prompt caching, let's first look at what happens during a typical request without caching enabled.

A typical request: our server sends Claude a user message, "Summarize this long text:" then a text placeholder.

When you send a message to Claude, it doesn't immediately start generating a response. Instead, Claude does a tremendous amount of preprocessing work on your input:

The first three of the steps below are work done on the input message only; the fourth generates the summary Claude returns.

  • Tokenizes the prompt into smaller pieces
  • Creates embeddings for each token
  • Adds context based on surrounding text
  • Only then generates the actual output text

After sending you the response, Claude throws away all this computational work - the tokenization, embeddings, and context analysis all get discarded.

Claude says "I'm ready to process the next request!" while the four steps listed above sit in a dashed box labeled "Trash".

The Problem with Discarding Work

This becomes inefficient when you make follow-up requests that include the same content. For example, in a conversation where you're asking Claude to refine a summary of the same long text:

Follow up request sends Claude the same summarize message as before, its summary, and a user message asking for more focus.

Claude has to repeat all the same preprocessing work on content it just analyzed moments ago. As Claude might think to itself: "I just processed that message and threw away all the work I did - I could have reused it!"

Follow-up request of three messages: a user request to summarize a long text, the summary, then a request for more focus.

How Prompt Caching Solves This

Prompt caching changes this workflow by saving the preprocessing work instead of discarding it:

Claude's preprocessing steps, such as tokenizing the prompt, now sit in the Cache box, and the Trash box is empty.

When you make an initial request, Claude performs all the usual preprocessing but stores the results in a cache instead of throwing them away. The cache acts like a lookup table that says "If I ever see this message again, I'll reuse this work I already did."

Cache table pairing a user message that asks Claude to summarize a long text with the three preprocessing steps it saves.

Key Benefits and Limitations

Prompt caching offers several advantages:

  • Faster responses: Requests using cached content execute more quickly
  • Lower costs: You pay less for the cached portions of your requests
  • Automatic optimization: The initial request writes to the cache, follow-up requests read from it

However, there are important limitations to keep in mind:

  • Cache duration: By default, cached content lives for 5 minutes, and each reuse refreshes that timer at no extra cost. You can optionally extend the lifetime to 1 hour, which carries a higher cache-write price.
  • Limited use cases: Only beneficial when you're repeatedly sending the same content
  • High frequency requirement: Most effective when the same content appears extremely frequently in your requests

Prompt caching works best for scenarios like document analysis workflows, where you're asking multiple questions about the same large document, or iterative editing tasks where the base content remains constant while you refine specific aspects.