Loading
Loading

Prompt caching is a powerful optimization feature that makes your API requests both faster and cheaper when you're repeatedly sending the same content to Claude. Let's explore how to implement it effectively in your applications.

How Prompt Caching Works

When you enable prompt caching, the first request writes content to a cache with a 5-minute default lifetime, and each time the cached content is used, that window refreshes at no extra cost. If you need a longer window, you can opt into a 1-hour cache duration for an additional cost. Follow-up requests read from this cache instead of processing the same content again. This is particularly valuable when you're sending:

  • Large system prompts (like a 6K token coding assistant prompt)
  • Complex tool schemas (like detailed definitions for several tools)
  • Repeated message content

The key insight is that caching only helps if you're repeatedly sending identical content - but in many applications, this happens extremely frequently.

Setting Up Tool Schema Caching

To cache your tool schemas, you need to add a cache control field to the last tool in your list. Here's the proper way to do it without modifying your original tool definitions:

python
if tools:
    tools_clone = tools.copy()
    last_tool = tools_clone[-1].copy()
    last_tool["cache_control"] = {"type": "ephemeral"}
    tools_clone[-1] = last_tool
    params["tools"] = tools_clone

This approach creates copies of both the tools list and the last tool schema before adding the cache control field. While you could directly modify tools[-1]["cache_control"], the copying approach prevents issues if you later reorder your tools.

System Prompt Caching

For system prompts, you need to structure them as a text block with cache control:

python
if system:
    params["system"] = [
        {
            "type": "text",
            "text": system,
            "cache_control": {"type": "ephemeral"}
        }
    ]

This converts your system prompt from a simple string into a structured format that supports caching.

Understanding Cache Behavior

When you run requests with caching enabled, you'll see different usage patterns in the response:

  • First request: cache_creation_input_tokens shows how many tokens were written - Claude writes to cache
  • Follow-up requests: cache_read_input_tokens shows the same number of tokens read back - Claude reads from cache
  • Changed content: New cache creation tokens appear

The cache is extremely sensitive - changing even a single character in your tools or system prompt invalidates the entire cache for that component.

Cache Ordering and Breakpoints

You can set multiple cache breakpoints in a single request. The order matters:

  1. Tools (if provided)
  2. System prompt (if provided)
  3. Messages

If you change your system prompt but keep the same tools, you'll see a partial cache read (for tools) and a cache write (for the new system prompt). You only get that partial read when the tools alone reach the minimum length, because a cache breakpoint whose content up to that point is under the minimum doesn't write anything. This granular caching means you only pay for processing the parts that actually changed.

Practical Considerations

Prompt caching is most effective when you have:

  • Consistent tool schemas across requests
  • Stable system prompts
  • Applications that make multiple requests with similar context

Remember that the default cache lasts 5 minutes (refreshed on each use), with a 1-hour option available at additional cost, so it's designed for applications with relatively frequent API usage rather than long-term storage.