Loading
Loading

Prompts in MCP define a set of user and assistant messages that can be used by the client. These prompts should be high quality, well-tested, and relevant to the overall purpose of the MCP server.

MCP server code defining a prompt named "format" that rewrites the contents of a document in Markdown format.

Implementing List Prompts

The first step is implementing the list_prompts method in your MCP client. This method retrieves all available prompts from the server:

python
async def list_prompts(self) -> list[types.Prompt]:
    result = await self.session().list_prompts()
    return result.prompts

This simple implementation calls the session's list_prompts method and returns the prompts array from the result.

Getting Individual Prompts

The get_prompt method retrieves a specific prompt with arguments interpolated into it. When you request a prompt, you provide arguments that get passed to the prompt function as keyword arguments:

python
async def get_prompt(self, prompt_name, args: dict[str, str]):
    result = await self.session().get_prompt(prompt_name, args)
    return result.messages

The method returns the messages from the result, which form a conversation that can be fed directly into Claude.

How Prompt Arguments Work

When you define a prompt function on the server side, it can accept parameters. For example, a document formatting prompt might expect a doc_id parameter:

python
def format_document(doc_id: str):
    # The doc_id gets interpolated into the prompt

When the client calls get_prompt, the arguments dictionary should contain the expected keys. The MCP server will pass these as keyword arguments to the prompt function, allowing dynamic content to be inserted into the prompt template.

Testing Prompts in the CLI

Once implemented, you can test prompts through the command-line interface. When you type a forward slash, available prompts appear as commands. Selecting a prompt may prompt you to choose from available options (like document IDs), and then the complete prompt gets sent to Claude.

Terminal running uv run main.py with "/format plan.md" typed and a file autocomplete list with plan.md highlighted.

The workflow looks like this:

  1. User selects a prompt (like "format")
  2. System prompts for required arguments (like which document to format)
  3. The prompt gets sent to Claude with the interpolated values
  4. Claude can then use tools to fetch additional data and complete the task

Terminal markdown with a resource table row reading "Development Team 5 FTE Phases 1-5" and a Risk Management section.

Prompt Best Practices

When creating prompts for your MCP server:

  • Make them relevant to your server's purpose
  • Test them thoroughly before deployment
  • Use clear, specific instructions
  • Design them to work well with your available tools
  • Consider what arguments users will need to provide

Prompts bridge the gap between predefined functionality and dynamic user needs, giving Claude structured starting points for complex tasks while maintaining flexibility through parameterization.