Loading
Loading

Providing examples in your prompts is one of the most effective prompt engineering techniques you'll use. This approach, known as "one-shot" or "multi-shot" prompting, involves giving Claude sample input/output pairs to guide its responses.

How Examples Work

Let's look at a sentiment analysis example. Say you want Claude to categorize whether a tweet is positive or negative:

The prompt for the tweet quoted below: it wraps the tweet in input_tweet tags and asks for "Positive" or "Negative".

The challenge here is sarcasm. A tweet like "Yeah, sure, that was the best movie I've seen since 'Plan 9 from Outer Space'" appears positive on the surface, but it's actually sarcastic and negative (Plan 9 is famously one of the worst movies ever made).

Adding Examples to Handle Corner Cases

To solve this, you can add examples that show Claude how to handle tricky cases:

The sentiment prompt, now with two examples: "Great game tonight!" to "Positive" and a sarcastic tweet to "Negative".

The improved prompt includes:

  • A clear positive example: "Great game tonight!" → "Positive"
  • A sarcastic example: "Oh yeah, I really needed a flight delay tonight! Excellent!" → "Negative"
  • Context explaining why sarcasm should be treated carefully

Notice how the examples are wrapped in XML tags like <sample_input> and <ideal_output>. This structure makes it crystal clear to Claude what each part represents.

When to Use Examples

Examples are particularly useful for:

  • Capturing corner cases or edge scenarios
  • Defining complex output formats (like specific JSON structures)
  • Showing the exact style or tone you want
  • Demonstrating how to handle ambiguous inputs

One-Shot vs Multi-Shot

One-Shot: Provide a single example to establish the pattern

Multi-Shot: Provide multiple examples to cover different scenarios

Use multi-shot when you need to handle various edge cases or want to show different types of valid responses.

Finding Good Examples from Evaluations

When running prompt evaluations, look for your highest-scoring outputs to use as examples:

Prompt Evaluation Report, each row giving a meal plan test case, its criteria, Claude's output and a score, here 10 and 8.

Find responses that scored 10 (or your highest available score) and use those input/output pairs as examples in your prompt. This helps Claude understand what "perfect" output looks like for your specific use case.

Adding Context to Examples

Don't just provide the input/output pair - explain why the output is good:

<ideal_output>
[Your example output here]
</ideal_output>

This example is well-structured, provides detailed information 
on food choices and quantities, and aligns with the athlete's 
goals and restrictions.

This additional context helps Claude understand the reasoning behind good responses, not just the format.

Best Practices

  • Always use XML tags to structure your examples clearly
  • Be explicit about what you're showing: "Here is an example input with an ideal response"
  • Include examples that address your most common failure cases
  • Explain why your example outputs are considered ideal
  • Keep examples relevant to your specific task

Examples are especially powerful because they show rather than tell. Instead of trying to describe exactly what you want in words, you demonstrate it directly. This makes your prompts much more reliable and helps Claude understand subtle requirements that might be hard to express in instructions alone.