Claude Academy
AI Fluency
Products
Resources
Search or ask
Loading
AI Fluency
Products
Resources
Courses
Quiz 1 of 8 · Building with the Claude API
Quiz on accessing Claude with the API
Academy
/
Courses
/
Building with the Claude API
Building with the Claude API
Quiz on accessing Claude with the API
Quiz 1
6 min
Loading
Previous lesson
Structured data
Next lesson
Prompt evaluation
Quiz 1 of 8 · Building with the Claude API
Quiz on accessing Claude with the API
Accessing Claude with the API
Accessing the API
Getting an API key
Making a request
Multi-Turn conversations
System prompts
Temperature
Response streaming
Structured data
Quiz on accessing Claude with the API
Quiz
Prompt evaluation
Prompt evaluation
A typical eval workflow
Generating test datasets
Running the eval
Model based grading
Code based grading
Quiz on prompt evaluation
Quiz
Prompt engineering techniques
Prompt engineering
Being clear and direct
Being specific
Structure with XML tags
Providing examples
Quiz on prompt engineering techniques
Quiz
Tool use with Claude
Introducing tool use
Project overview
Tool functions
Tool schemas
Handling message blocks
Sending tool results
Multi-turn conversations with tools
Implementing multiple turns
Using multiple tools
Fine grained tool calling
The text edit tool
The web search tool
Quiz on tool use with Claude
Quiz
RAG and Agentic Search
Introducing Retrieval Augmented Generation
Text chunking strategies
Text embeddings
The full RAG flow
Implementing the RAG flow
BM25 lexical search
A Multi-Index RAG pipeline
Features of Claude
Extended thinking
Image support
PDF support
Citations
Prompt caching
Rules of prompt caching
Prompt caching in action
Code execution and the Files API
Quiz on features of Claude
Quiz
Model Context Protocol
Introducing MCP
MCP clients
Project setup
Defining tools with MCP
The server inspector
Implementing a client
Defining resources
Accessing resources
Defining prompts
Prompts in the client
Quiz on Model Context Protocol
Quiz
Anthropic apps - Claude Code and computer use
Anthropic apps
Claude Code setup
Claude Code in action
Enhancements with MCP servers
Agents and workflows
Agents and workflows
Parallelization workflows
Chaining workflows
Routing workflows
Agents and tools
Environment inspection
Workflows vs agents
Quiz on Agents and Workflows
Quiz
Final assessment
Final Assessment
Quiz
Completion badge