Claude Academy
AI Fluency
Products
Resources
Search or ask
Loading
AI Fluency
Products
Resources
Courses
Quiz 7 of 8 · Building with the Claude API
Quiz on Agents and Workflows
Academy
/
Courses
/
Building with the Claude API
Building with the Claude API
Quiz on Agents and Workflows
Quiz 7
5 min
Loading
Previous lesson
Workflows vs agents
Next lesson
Final Assessment
Quiz 7 of 8 · Building with the Claude API
Quiz on Agents and Workflows
Accessing Claude with the API
Accessing the API
Getting an API key
Making a request
Multi-Turn conversations
System prompts
Temperature
Response streaming
Structured data
Quiz on accessing Claude with the API
Quiz
Prompt evaluation
Prompt evaluation
A typical eval workflow
Generating test datasets
Running the eval
Model based grading
Code based grading
Quiz on prompt evaluation
Quiz
Prompt engineering techniques
Prompt engineering
Being clear and direct
Being specific
Structure with XML tags
Providing examples
Quiz on prompt engineering techniques
Quiz
Tool use with Claude
Introducing tool use
Project overview
Tool functions
Tool schemas
Handling message blocks
Sending tool results
Multi-turn conversations with tools
Implementing multiple turns
Using multiple tools
Fine grained tool calling
The text edit tool
The web search tool
Quiz on tool use with Claude
Quiz
RAG and Agentic Search
Introducing Retrieval Augmented Generation
Text chunking strategies
Text embeddings
The full RAG flow
Implementing the RAG flow
BM25 lexical search
A Multi-Index RAG pipeline
Features of Claude
Extended thinking
Image support
PDF support
Citations
Prompt caching
Rules of prompt caching
Prompt caching in action
Code execution and the Files API
Quiz on features of Claude
Quiz
Model Context Protocol
Introducing MCP
MCP clients
Project setup
Defining tools with MCP
The server inspector
Implementing a client
Defining resources
Accessing resources
Defining prompts
Prompts in the client
Quiz on Model Context Protocol
Quiz
Anthropic apps - Claude Code and computer use
Anthropic apps
Claude Code setup
Claude Code in action
Enhancements with MCP servers
Agents and workflows
Agents and workflows
Parallelization workflows
Chaining workflows
Routing workflows
Agents and tools
Environment inspection
Workflows vs agents
Quiz on Agents and Workflows
Quiz
Final assessment
Final Assessment
Quiz
Completion badge