Claude Academy
AI Fluency
Products
Resources
Search
Loading
AI Fluency
Products
Resources
Courses
Quiz 5 of 8 · Building with the Claude API
Quiz on features of Claude
Academy
/
Courses
/
Building with the Claude API
Building with the Claude API
Quiz on features of Claude
Quiz 5
5 min
Loading
Previous lesson
Code execution and the Files API
Next lesson
Introducing MCP
Quiz 5 of 8 · Building with the Claude API
Quiz on features of Claude
Accessing Claude with the API
Accessing the API
Getting an API key
Making a request
Multi-Turn conversations
System prompts
Temperature
Response streaming
Structured data
Quiz on accessing Claude with the API
Quiz
Prompt evaluation
Prompt evaluation
A typical eval workflow
Generating test datasets
Running the eval
Model based grading
Code based grading
Quiz on prompt evaluation
Quiz
Prompt engineering techniques
Prompt engineering
Being clear and direct
Being specific
Structure with XML tags
Providing examples
Quiz on prompt engineering techniques
Quiz
Tool use with Claude
Introducing tool use
Project overview
Tool functions
Tool schemas
Handling message blocks
Sending tool results
Multi-turn conversations with tools
Implementing multiple turns
Using multiple tools
Fine grained tool calling
The text edit tool
The web search tool
Quiz on tool use with Claude
Quiz
RAG and Agentic Search
Introducing Retrieval Augmented Generation
Text chunking strategies
Text embeddings
The full RAG flow
Implementing the RAG flow
BM25 lexical search
A Multi-Index RAG pipeline
Features of Claude
Extended thinking
Image support
PDF support
Citations
Prompt caching
Rules of prompt caching
Prompt caching in action
Code execution and the Files API
Quiz on features of Claude
Quiz
Model Context Protocol
Introducing MCP
MCP clients
Project setup
Defining tools with MCP
The server inspector
Implementing a client
Defining resources
Accessing resources
Defining prompts
Prompts in the client
Quiz on Model Context Protocol
Quiz
Anthropic apps - Claude Code and computer use
Anthropic apps
Claude Code setup
Claude Code in action
Enhancements with MCP servers
Agents and workflows
Agents and workflows
Parallelization workflows
Chaining workflows
Routing workflows
Agents and tools
Environment inspection
Workflows vs agents
Quiz on Agents and Workflows
Quiz
Final assessment
Final Assessment
Quiz
Completion badge