Claude Academy
AI Fluency
Products
Resources
Search or ask
Loading
AI Fluency
Products
Resources
Courses
Quiz 2 of 8 · Building with the Claude API
Quiz on prompt evaluation
Academy
/
Courses
/
Building with the Claude API
Building with the Claude API
Quiz on prompt evaluation
Quiz 2
5 min
Loading
Previous lesson
Code based grading
Next lesson
Prompt engineering
Quiz 2 of 8 · Building with the Claude API
Quiz on prompt evaluation
Accessing Claude with the API
Accessing the API
Getting an API key
Making a request
Multi-Turn conversations
System prompts
Temperature
Response streaming
Structured data
Quiz on accessing Claude with the API
Quiz
Prompt evaluation
Prompt evaluation
A typical eval workflow
Generating test datasets
Running the eval
Model based grading
Code based grading
Quiz on prompt evaluation
Quiz
Prompt engineering techniques
Prompt engineering
Being clear and direct
Being specific
Structure with XML tags
Providing examples
Quiz on prompt engineering techniques
Quiz
Tool use with Claude
Introducing tool use
Project overview
Tool functions
Tool schemas
Handling message blocks
Sending tool results
Multi-turn conversations with tools
Implementing multiple turns
Using multiple tools
Fine grained tool calling
The text edit tool
The web search tool
Quiz on tool use with Claude
Quiz
RAG and Agentic Search
Introducing Retrieval Augmented Generation
Text chunking strategies
Text embeddings
The full RAG flow
Implementing the RAG flow
BM25 lexical search
A Multi-Index RAG pipeline
Features of Claude
Extended thinking
Image support
PDF support
Citations
Prompt caching
Rules of prompt caching
Prompt caching in action
Code execution and the Files API
Quiz on features of Claude
Quiz
Model Context Protocol
Introducing MCP
MCP clients
Project setup
Defining tools with MCP
The server inspector
Implementing a client
Defining resources
Accessing resources
Defining prompts
Prompts in the client
Quiz on Model Context Protocol
Quiz
Anthropic apps - Claude Code and computer use
Anthropic apps
Claude Code setup
Claude Code in action
Enhancements with MCP servers
Agents and workflows
Agents and workflows
Parallelization workflows
Chaining workflows
Routing workflows
Agents and tools
Environment inspection
Workflows vs agents
Quiz on Agents and Workflows
Quiz
Final assessment
Final Assessment
Quiz
Completion badge