Claude Academy
AI Fluency
Products
Resources
Search
Loading
AI Fluency
Products
Resources
Courses
Quiz 4 of 8 · Building with the Claude API
Quiz on tool use with Claude
Academy
/
Courses
/
Building with the Claude API
Building with the Claude API
Quiz on tool use with Claude
Quiz 4
5 min
Loading
Previous lesson
The web search tool
Next lesson
Introducing Retrieval Augmented Generation
Quiz 4 of 8 · Building with the Claude API
Quiz on tool use with Claude
Accessing Claude with the API
Accessing the API
Getting an API key
Making a request
Multi-Turn conversations
System prompts
Temperature
Response streaming
Structured data
Quiz on accessing Claude with the API
Quiz
Prompt evaluation
Prompt evaluation
A typical eval workflow
Generating test datasets
Running the eval
Model based grading
Code based grading
Quiz on prompt evaluation
Quiz
Prompt engineering techniques
Prompt engineering
Being clear and direct
Being specific
Structure with XML tags
Providing examples
Quiz on prompt engineering techniques
Quiz
Tool use with Claude
Introducing tool use
Project overview
Tool functions
Tool schemas
Handling message blocks
Sending tool results
Multi-turn conversations with tools
Implementing multiple turns
Using multiple tools
Fine grained tool calling
The text edit tool
The web search tool
Quiz on tool use with Claude
Quiz
RAG and Agentic Search
Introducing Retrieval Augmented Generation
Text chunking strategies
Text embeddings
The full RAG flow
Implementing the RAG flow
BM25 lexical search
A Multi-Index RAG pipeline
Features of Claude
Extended thinking
Image support
PDF support
Citations
Prompt caching
Rules of prompt caching
Prompt caching in action
Code execution and the Files API
Quiz on features of Claude
Quiz
Model Context Protocol
Introducing MCP
MCP clients
Project setup
Defining tools with MCP
The server inspector
Implementing a client
Defining resources
Accessing resources
Defining prompts
Prompts in the client
Quiz on Model Context Protocol
Quiz
Anthropic apps - Claude Code and computer use
Anthropic apps
Claude Code setup
Claude Code in action
Enhancements with MCP servers
Agents and workflows
Agents and workflows
Parallelization workflows
Chaining workflows
Routing workflows
Agents and tools
Environment inspection
Workflows vs agents
Quiz on Agents and Workflows
Quiz
Final assessment
Final Assessment
Quiz
Completion badge