Loading
Loading

When building chat applications with Claude, there's a significant user experience challenge: responses can take 10-30 seconds to generate, leaving users staring at a loading spinner. The solution is response streaming, which lets users see text appear chunk by chunk as Claude generates it, creating a much more responsive feel.

Chat app sends "What is quantum computing?" to our server, which relays it to Claude and gets an assistant message back.

The Problem with Standard Responses

In a typical chat setup, your server sends a user message to Claude and waits for the complete response before sending anything back to the client. This creates an awkward delay where users have no feedback that anything is happening.

Our server passes "What is quantum computing?" to Claude, which can take 10-30s, while the app's AI reply shows three dots.

How Streaming Works

With streaming enabled, Claude immediately sends back an initial response indicating it has received your request and is starting to generate text. Then you receive a series of events, each containing a small piece of the overall response.

Claude replies to "What is quantum computing?" with an initial response, then the events "Quantum", "computing" and "is".

Your server can forward these text chunks to your client application as they arrive, allowing users to see the response building up word by word. All of these events are part of a single request to Claude.

Understanding Stream Events

When you enable streaming, Claude sends back several types of events:

  • MessageStart - A new message is being sent
  • ContentBlockStart - Start of a new block containing text, tool use, or other content
  • ContentBlockDelta - Chunks of the actual generated text
  • ContentBlockStop - The current content block has been completed
  • MessageDelta - The current message is complete
  • MessageStop - End of information about the current message

The stream event types listed above arriving in order from Claude, with ContentBlockDelta repeated three times.

The ContentBlockDelta events contain the actual generated text that you'll want to display to users.

Basic Streaming Implementation

To enable streaming, add stream=True to your messages.create call:

python
messages = []
add_user_message(messages, "Write a 1 sentence description of a fake database")

stream = client.messages.create(
    model=model,
    max_tokens=1000,
    messages=messages,
    stream=True
)

for event in stream:
    print(event)

Notebook output for the streaming code above, starting with a RawMessageStartEvent and then a RawContentBlockStartEvent.

Simplified Text Streaming

Rather than manually parsing events, you can use the SDK's simplified streaming interface that extracts just the text content:

python
with client.messages.stream(
    model=model,
    max_tokens=1000,
    messages=messages
) as stream:
    for text in stream.text_stream:
        print(text, end="")

This approach automatically filters out everything except the actual text content, which is usually what you need for displaying responses to users.

Getting the Complete Message

While streaming individual chunks is great for user experience, you often need the complete message for storage or further processing. After streaming completes, you can get the assembled final message:

python
with client.messages.stream(
    model=model,
    max_tokens=1000,
    messages=messages
) as stream:
    for text in stream.text_stream:
        # Send each chunk to your client
        pass
    
    # Get the complete message for database storage
    final_message = stream.get_final_message()

This gives you the best of both worlds: real-time streaming for users and a complete message object for your application logic.