Loading
Loading

Routing workflows solve a common problem in AI applications: different types of user requests need different handling approaches. Instead of using a one-size-fits-all prompt, you can categorize incoming requests and route them to specialized processing pipelines.

The Problem with Generic Prompts

Consider a social media marketing tool that generates video scripts from user topics. A user might enter "programming" or "surfing" as their topic, but these should produce very different types of content:

Timed video scripts for the topics Programming and Surfing: one explains Python functions, the other celebrates surfing.

Programming topics call for educational content with clear explanations and definitions. Surfing topics work better with entertainment-focused scripts that emphasize excitement and visual appeal. A single generic prompt can't handle both effectively.

Setting Up Content Categories

The first step is defining the different types of content your application might need to generate. You might categorize requests into genres like:

  • Entertainment - High-energy, culturally relevant content with trendy language
  • Educational - Clear, engaging explanations with relatable examples
  • Comedy - Sharp, unexpected content with clever observations and timing
  • Personal vlog - Authentic, intimate content with conversational storytelling
  • Reviews - Decisive, experience-based content highlighting strengths and weaknesses
  • Storytelling - Immersive content using vivid details and emotional connection

Table pairing each of the six video genres above with a full script generation prompt containing a "TOPIC" placeholder.

Each category gets its own specialized prompt template. For example, the educational prompt might ask Claude to "develop a clear, engaging script that transforms complex information into digestible insights using relatable examples and thought-provoking questions."

How Routing Works in Practice

The routing process happens in two steps:

  1. Categorization - Send the user's topic to Claude with a request to categorize it into one of your predefined genres
  2. Specialized Processing - Use the category result to select the appropriate prompt template and generate content

The server sends the categorization prompt below as a user message and Claude returns the assistant message "Educational".

For example, if a user enters "Python functions" as their topic, you'd first ask Claude to categorize it:

Categorize the topic of a video into one of the listed categories:
<topic>Python functions</topic>

<categories>
- Educational
- Entertainment  
- Comedy
- Personal vlog
- Reviews
- Storytelling
</categories>

Claude responds with "Educational", so you then use the educational prompt template to generate the actual script content.

Server sends the educational prompt about Python functions to Claude, which replies with a placeholder educational script.

Routing Workflow Architecture

A routing workflow follows this pattern:

Diagram of a router that sends the user input to only one of three paths, each a workflow, prompt, set of tools, etc.

  • User input goes to a router component first
  • The router categorizes the request using an initial Claude call
  • Based on the category, the input gets forwarded to one specific processing pipeline
  • Each pipeline can have its own workflow, prompts, or tools optimized for that category

The key insight is that user input only goes to one specialized pipeline, not all of them. This allows each pipeline to be highly optimized for its specific use case.

When to Use Routing

Routing workflows work well when:

  • Your application handles diverse types of requests that need different approaches
  • You can clearly define categories that cover your use cases
  • The categorization step can be handled reliably by Claude
  • The performance benefit of specialized processing outweighs the overhead of the routing step

This pattern is especially valuable for customer service bots, content generation tools, and any application where the "right" response depends heavily on understanding the type of request being made.