Loading
Loading

Prompt caching in Claude works by storing the computational work done on your messages so it can be reused in follow-up requests. This makes subsequent requests both faster and cheaper to execute, but only when you're repeatedly sending identical content.

The process is straightforward: your initial request writes processing work to the cache, and follow-up requests can read from that cache instead of reprocessing the same content. By default, the cache lives for 5 minutes, so this feature is only useful if you're repeatedly sending the same content within that timeframe. Many applications do this. If you need longer, a 1-hour cache duration is also available at a higher cache-write price.

Cache Breakpoints

Caching isn't enabled automatically - you need to manually add cache breakpoints to specific blocks in your messages. Here's how it works:

  • Work done on messages is not cached automatically
  • You must manually add a 'cache breakpoint' to a block
  • Work done for everything before the breakpoint will be cached
  • Cache will only be used on follow-up requests if the content up to and including the breakpoint is identical

A user message with a long prompt text block and a cache_control field set to type "ephemeral", the cache breakpoint.

To add a cache breakpoint, you need to use the longhand form for writing text blocks instead of the shorthand:

Shorthand user_message with content "Hi there!" next to longhand with a text block plus cache_control type "ephemeral".

The shorthand form doesn't provide a place to add the cache control field, so you must use the expanded format with the cache_control field set to {"type": "ephemeral"}.

How Cache Breakpoints Work

When you place a cache breakpoint in a message, Claude caches all the processing work up to and including that breakpoint. Content after the breakpoint is processed normally without caching.

Work to process the "Summarize this" block with the breakpoint is cached, while the later "Focus on" block is not.

For the cache to be useful in follow-up requests, the content must be identical up to the breakpoint. Even small changes like adding the word "please" will invalidate the cache and force Claude to reprocess everything.

The breakpoint sits in the last user message, so Claude's work on the earlier user and assistant messages is cached too.

Cross-Message Caching

Cache breakpoints can span across multiple messages and message types. If you place a breakpoint in a later message, all previous messages (user, assistant, etc.) will be included in the cached content.

The breakpoint sits on the last user message, "Focus the summary on", so Claude reads cached work for all three messages.

This is particularly useful for conversations where you want to cache the entire context up to a certain point.

System Prompts and Tools

You're not limited to text blocks - cache breakpoints can be added to:

  • System prompts
  • Tool definitions
  • Image blocks
  • Tool use and tool result blocks

A cache_control field set to type "ephemeral" in the last tool definition and in the system prompt block, caching both.

System prompts and tool definitions are excellent candidates for caching since they rarely change between requests. This is often where you'll get the most benefit from prompt caching.

Cache Ordering

Behind the scenes, Claude processes your request components in a specific order: tools first, then system prompt, then messages. Understanding this order helps you place breakpoints effectively.

Tool 3 is the cache breakpoint in Request 1, above the system prompt and messages; Request 2 shows only Tool 1 to Tool 3.

You can add up to four cache breakpoints total. For example, you might cache your tools, then add another breakpoint partway through your conversation history. This gives you flexibility in what gets cached when different parts of your request change.

Cache breakpoints in request 1 at tool 3 and an assistant message; request 2 repeats tools 1 to 3 and the tool 3 breakpoint.

Minimum Content Length

There's a minimum length for caching, and it depends on the model. For Claude Haiku 4.5, the model this course uses, content must be at least 4,096 tokens long to be cached. This is the sum of all messages and blocks you're trying to cache, not individual blocks.

A message like "Hi there!" is far too short to be cached, but a genuinely long prompt reaches the minimum. Content under the minimum is simply processed without caching, and no error comes back. To tell, look at the response's usage: cache_creation_input_tokens and cache_read_input_tokens will both be 0.

The key to effective prompt caching is identifying which parts of your requests stay consistent across multiple calls and placing breakpoints strategically to maximize reuse while minimizing cache invalidation.