Loading
Loading

Now that we have our evaluation dataset ready, it's time to build the core evaluation pipeline. This involves taking each test case, merging it with our prompt, feeding it to Claude, and then grading the results.

A prompt with a question placeholder, three test questions such as "What's 2+2?", and Claude's replies such as "2 + 2 = 4".

The evaluation process follows a clear workflow: we take our dataset of test cases, combine each one with our prompt template, send it to Claude for processing, and then evaluate the output using a grader system.

Building the Core Functions

The evaluation pipeline consists of three main functions, each with a specific responsibility. Let's start with the simplest one - the function that handles individual prompts.

The run_prompt Function

This function takes a test case and merges it with our prompt template:

python
def run_prompt(test_case):
    """Merges the prompt and test case input, then returns the result"""
    prompt = f"""
Please solve the following task:

{test_case["task"]}
"""
    
    messages = []
    add_user_message(messages, prompt)
    output = chat(messages)
    return output

Right now, we're keeping the prompt extremely simple. We're not including any formatting instructions, so Claude will likely return more verbose output than we need. We'll refine this later as we iterate on our prompt design.

The run_test_case Function

This function orchestrates running a single test case and grading the result:

python
def run_test_case(test_case):
    """Calls run_prompt, then grades the result"""
    output = run_prompt(test_case)
    
    # TODO - Grading
    score = 10
    
    return {
        "output": output,
        "test_case": test_case,
        "score": score
    }

For now, we're using a hardcoded score of 10. The grading logic is where we'll spend significant time in upcoming sections, but this placeholder lets us test the overall pipeline.

The run_eval Function

This function coordinates the entire evaluation process:

python
def run_eval(dataset):
    """Loads the dataset and calls run_test_case with each case"""
    results = []
    
    for test_case in dataset:
        result = run_test_case(test_case)
        results.append(result)
    
    return results

This function processes every test case in our dataset and collects all the results into a single list.

Running the Evaluation

To execute our evaluation pipeline, we load our dataset and run it through our functions:

python
with open("dataset.json", "r") as f:
    dataset = json.load(f)

results = run_eval(dataset)

The first time you run this, expect it to take some time - even with Claude Haiku, it can take around 30 seconds to process a full dataset. We'll cover optimization techniques later.

Examining the Results

The evaluation returns a structured JSON array where each object represents one test case result:

python
print(json.dumps(results, indent=2))

A prompt with a question placeholder, three test questions such as "What's 2+2?", and Claude's replies such as "2 + 2 = 4".

Each result contains three key pieces of information:

  • output: The complete response from Claude
  • test_case: The original test case that was processed
  • score: The evaluation score (currently hardcoded)

As you can see in the output, Claude generates quite verbose responses since we haven't provided specific formatting instructions yet. This is exactly the kind of issue we'll address as we refine our prompts.

Grader stage of the eval pipeline highlighted: the three question and answer pairs go into a grader, scored 10, 4 and 9.

What We've Accomplished

At this point, we've successfully built the core evaluation pipeline. We can take our dataset, process it through Claude, and collect structured results. The major missing piece is the grading system - that hardcoded score of 10 needs to be replaced with actual evaluation logic.

This pipeline represents the foundation of most AI evaluation systems. While it may seem simple, you've just built the majority of what an eval pipeline actually does. The complexity comes in the details - better prompts, sophisticated grading, and performance optimizations.

Next, we'll dive into the critical topic of graders, which will transform our hardcoded scores into meaningful evaluations of Claude's performance.