Loading
Loading

After Claude requests a tool call, you need to execute the function and send the results back. This completes the tool use workflow by providing Claude with the information it requested.

Running the Tool Function

When Claude responds with a tool use block, you extract the input parameters and call your function. Here's how to access the tool parameters:

python
tool_use = next(b for b in response.content if b.type == "tool_use")
tool_use.input

Find the block by its type, not its position. Claude doesn't always write text before the tool use block, so a fixed index such as response.content[1] can raise an IndexError.

tool_use.input is a dictionary of the arguments Claude wants to pass to your function. Since your function expects keyword arguments rather than a dictionary, you use Python's unpacking syntax:

python
get_current_datetime(**tool_use.input)

Notebook cell running the unpacking call, which returns the time string "14:41:05".

Tool Result Block

After running the tool function, you need to send the results back to Claude using a tool result block. This block goes inside a user message and tells Claude what happened when you executed the tool.

Example tool result JSON with type "tool_result", content "12:47:13", is_error False and a matching tool_use_id.

The tool result block has several important properties:

  • tool_use_id - Must match the id of the ToolUse block that this ToolResult corresponds to
  • content - Output from running your tool, serialized as a string
  • is_error - True if an error occurred

Handling Multiple Tool Calls

Claude can request multiple tool calls in a single response. For example, if a user asks "What's 10 + 10 and what's 30 + 30?", Claude might respond with two separate ToolUse blocks.

Claude sends calculator tool use blocks ab3 for 10 + 10 and po9 for 30 + 30; results return as po9 output 60 then ab3 20.

Each tool call gets a unique ID, and you must match these IDs when sending back results. This ensures Claude knows which result corresponds to which request, even if the results arrive in a different order.

Claude returns tool uses ab3 for 10 + 10 and po9 for 30 + 30; our server replies po9 output 60, then ab3 output 20.

Building the Follow-up Request

Your follow-up request to Claude must include the complete conversation history plus the new tool result. Here's the structure:

python
messages.append({
    "role": "user",
    "content": [{
        "type": "tool_result",
        "tool_use_id": tool_use.id,
        "content": "15:04:22",
        "is_error": False
    }]
})

The complete message history now contains:

  • Original user message
  • Assistant message with tool use block
  • User message with tool result block

Making the Final Request

When sending the follow-up request, you must still include the tool schema even though you're not expecting Claude to make another tool call. Claude needs the schema to understand the tool references in your conversation history.

python
client.messages.create(
    model=model,
    max_tokens=1000,
    messages=messages,
    tools=[get_current_datetime_schema]
)

Our server sends Claude the tool schema, the question "Whats the current time?", the tool use and tool result blocks.

Claude will then respond with a final message that incorporates the tool results into a natural response for the user. The tool use workflow is now complete - you've successfully enabled Claude to access real-time information through your custom function.