Loading
Loading

When you need Claude to generate structured data like JSON, Python code, or bulleted lists, you'll often run into a common problem: Claude wants to be helpful and add explanatory text around your content. While this is usually great, sometimes you need just the raw data with nothing else.

Consider building a web app that generates AWS EventBridge rules. Users enter a description, click generate, and expect to see clean JSON they can immediately copy and use. If Claude returns the JSON wrapped in markdown code blocks with explanatory text, users can't simply copy the entire response - they have to manually select just the JSON portion.

EventBridge Rule Generator app: input "Rule to monitor EC2 instances", a Generate button, and clean JSON with a copy button.

The Problem with Default Responses

By default, when you ask Claude to generate JSON, you might get something like this:

markdown
```json
{
  "source": ["aws.ec2"],
  "detail-type": ["EC2 Instance State-change Notification"],
  "detail": {
    "state": ["running"]
  }
}
```

This rule captures EC2 instance state changes when instances start running.

The JSON is correct, but it's wrapped in markdown formatting and includes explanatory text. For a web app where users need to copy the raw JSON, this creates friction in the user experience.

The Solution: Assistant Message Prefilling + Stop Sequences

You can combine assistant message prefilling with stop sequences to get exactly the content you want. A stop sequence is a string that ends the response as soon as Claude generates it, so first let the chat function take a list of them:

python
def chat(messages, system=None, temperature=1.0, stop_sequences=[]):
    params = {
        "model": model,
        "max_tokens": 1000,
        "messages": messages,
        "temperature": temperature
    }
    if system:
        params["system"] = system
    if stop_sequences:
        params["stop_sequences"] = stop_sequences

    message = client.messages.create(**params)
    return message.content[0].text

Here's how the two work together:

python
messages = []

add_user_message(messages, "Generate a very short event bridge rule as json")
add_assistant_message(messages, "```json")

text = chat(messages, stop_sequences=["```"])

This technique works by:

  1. The user message tells Claude what to generate
  2. The prefilled assistant message makes Claude think it already started a markdown code block
  3. Claude continues by writing just the JSON content
  4. When Claude tries to close the code block with ```, the stop sequence immediately ends generation

A stop sequence and a prefilled assistant message that opens a json block make Claude write only the JSON, not a description.

The result is clean JSON with no extra formatting:

json
{
  "source": ["aws.ec2"],
  "detail-type": ["EC2 Instance State-change Notification"],
  "detail": {
    "state": ["running"]
  }
}

Processing the Response

You might notice some extra newline characters in the response. These are easy to handle:

python
import json

# Clean up and parse the JSON
clean_json = json.loads(text.strip())

Beyond JSON

This technique isn't limited to JSON generation. Use it anytime you need structured data without commentary:

  • Python code snippets
  • Bulleted lists
  • CSV data
  • Any formatted content where you want just the content, not explanations

The key is identifying what Claude naturally wants to wrap your content in, then using that as your prefill and stop sequence. For code, it's usually markdown code blocks. For lists, it might be different formatting markers.

This approach gives you precise control over Claude's output format, making it much easier to integrate AI-generated content into applications where clean, structured data is essential.