Loading
Loading

System prompts are a powerful way to customize how Claude responds to user input. Instead of getting generic answers, you can shape Claude's tone, style, and approach to match your specific use case.

Math Tutor Specialist requirements, listed below, beside a chat window where the AI reply shows three dots.

Why System Prompts Matter

Consider building a math tutor chatbot. When a student asks "How do I solve 5x + 2 = 3 for x?", you want Claude to act like a real tutor, not just spit out the answer. A good math tutor should:

  • Initially give hints rather than complete solutions
  • Patiently walk students through problems step by step
  • Show solutions for similar problems as examples

You definitely don't want Claude to:

  • Immediately give direct answers
  • Tell students to just use a calculator

How System Prompts Work

Three benefits of system prompts, which customize Claude's tone and style of response, with the math tutor code shown below.

System prompts provide Claude with guidance on how to respond. You define them as plain strings and pass them into the create function call. The key benefits are:

  • System prompts provide Claude guidance on how to respond
  • Claude will try to respond in the same way someone in the specified role would respond
  • Helps keep Claude on task

Here's the basic structure:

python
system_prompt = """
You are a patient math tutor.
Do not directly answer a student's questions.
Guide them to a solution step by step.
"""

client.messages.create(
    model=model,
    messages=messages,
    max_tokens=1000,
    system=system_prompt
)

Seeing the Difference

Without a system prompt, Claude gives a complete step-by-step solution immediately. This might be helpful, but it doesn't encourage the student to think through the problem themselves.

With the math tutor system prompt, Claude's response changes dramatically. Instead of providing the full solution, Claude asks guiding questions like "What do you think would be a good first step to isolate x? Consider what operation we might need to perform on both sides to start moving terms around."

Building a Flexible Chat Function

Rather than hard-coding system prompts, you can make your chat function more reusable by accepting system prompts as parameters:

python
def chat(messages, system=None):
    params = {
        "model": model,
        "max_tokens": 1000,
        "messages": messages,
    }
    
    if system:
        params["system"] = system
    
    message = client.messages.create(**params)
    return message.content[0].text

This approach handles an important detail: Claude's API doesn't accept system=None, so you need to conditionally include the system parameter only when it's provided.

Now you can call your chat function with or without a system prompt:

python
# Without system prompt
answer = chat(messages)

# With system prompt
system = """
You are a patient math tutor.
Do not directly answer a student's questions.
Guide them to a solution step by step.
"""
answer = chat(messages, system=system)

System prompts are essential for creating AI applications that behave consistently and appropriately for their intended purpose. They transform generic AI responses into specialized, role-appropriate interactions.