Loading
Loading

Text chunking is one of the most critical steps in building a RAG (Retrieval Augmented Generation) pipeline. How you break up your documents directly impacts the quality of your entire system. A poor chunking strategy can lead to irrelevant context being inserted into your prompts, causing your AI to give completely wrong answers.

A source document, an annual financial report, split into six chunks labeled Chunk 1 through Chunk 6.

Consider this example: you have a document with sections on medical research and software engineering. If you chunk poorly, a user asking "How many bugs did engineers fix this year?" might get information about medical research instead of software engineering, simply because the medical section happened to contain the word "bug" in a different context.

The user's question and a chunk are inserted into the prompt, where the chunk calls XDR-47 a "bug" we have not seen before.

This is why choosing the right chunking strategy matters so much. Let's explore three main approaches.

Size-Based Chunking

Size-based, structure-based and semantic-based chunking compared side by side with tradeoffs, all described below.

Size-based chunking is the simplest approach - you divide your text into strings of equal length. If you have a 325-character document, you might split it into three chunks of roughly 108 characters each.

Size-based chunking cuts words: chunk 1 ends "signific", chunk 2 starts "ant" and ends "Engineeri".

This method is easy to implement and works with any type of document, but it has clear downsides:

  • Words get cut off mid-sentence
  • Chunks lose important context from surrounding text
  • Section headers might be separated from their content

Three size-based chunks that split words mid-word: "signific" then "ant", and "Software Engineeri" then "ng".

To address these issues, you can add overlap between chunks. This means each chunk includes some characters from the neighboring chunks, providing better context and ensuring complete words and sentences.

The outlined chunk in the source document becomes an output chunk that spans both section headers and ends mid-sentence.

Here's a basic implementation:

python
def chunk_by_char(text, chunk_size=150, chunk_overlap=20):
    chunks = []
    start_idx = 0
    
    while start_idx < len(text):
        end_idx = min(start_idx + chunk_size, len(text))
        chunk_text = text[start_idx:end_idx]
        chunks.append(chunk_text)
        
        start_idx = (
            end_idx - chunk_overlap if end_idx < len(text) else len(text)
        )
    
    return chunks

Structure-Based Chunking

Structure-based chunking divides text based on the document's natural structure - headers, paragraphs, and sections. This works great when you have well-formatted documents like Markdown files.

Source document split into three chunks: the opening line, Section 1 Medical Research, Section 2 Software Engineering.

For a Markdown document, you can split on header markers:

python
import re

def chunk_by_section(document_text):
    pattern = r"\n## "
    return re.split(pattern, document_text)

This approach gives you the cleanest, most meaningful chunks because each one represents a complete section. However, it only works when you have guarantees about your document structure. Many real-world documents are plain text or PDFs without clear structural markers.

Semantic-Based Chunking

Semantic-based chunking is the most sophisticated approach. You divide text into sentences, then use natural language processing to determine how related consecutive sentences are. You build chunks from groups of related sentences.

This method is computationally expensive but produces the most relevant chunks. It requires understanding the meaning of individual sentences and is more complex to implement than the other strategies.

Sentence-Based Chunking

A practical middle ground is chunking by sentences. You split the text into individual sentences using regular expressions, then group them into chunks with optional overlap:

python
def chunk_by_sentence(text, max_sentences_per_chunk=5, overlap_sentences=1):
    sentences = re.split(r"(?<=[.!?])\s+", text)
    
    chunks = []
    start_idx = 0
    
    while start_idx < len(sentences):
        end_idx = min(start_idx + max_sentences_per_chunk, len(sentences))
        current_chunk = sentences[start_idx:end_idx]
        chunks.append(" ".join(current_chunk))
        
        start_idx += max_sentences_per_chunk - overlap_sentences
        
        if start_idx < 0:
            start_idx = 0
    
    return chunks

Choosing Your Strategy

Your choice depends entirely on your use case and document guarantees:

  • Structure-based: Best results when you control document formatting (like internal company reports)
  • Sentence-based: Good middle ground for most text documents
  • Size-based: Most reliable fallback that works with any content type, including code

Size-based chunking with overlap is often the go-to choice in production because it's simple, reliable, and works with any document type. While it may not give perfect results, it consistently produces reasonable chunks that won't break your pipeline.

Remember: there's no single "best" chunking strategy. The right approach depends on your specific documents, use cases, and the trade-offs you're willing to make between implementation complexity and chunk quality.