Loading
Loading

After breaking a document into chunks, the next step in a RAG pipeline is finding which chunks are most relevant to a user's question. This is essentially a search problem - you need to look through all your text chunks and identify the ones that relate to what the user is asking about.

User question "How many bugs did engineers fix this year?" and three text chunks, one calling XDR-47 a "bug".

The most common approach for finding relevant chunks is semantic search. Unlike keyword-based search that looks for exact word matches, semantic search uses text embeddings to understand the meaning and context of both the user's question and each text chunk.

"How many bugs did engineers fix this year?" above a medical chunk that says "bug" and a software one on infection vectors.

Text Embeddings

A text embedding is a numerical representation of the meaning contained in some text. Think of it as converting words and sentences into a format that computers can work with mathematically.

"I'm very happy today!", "That movie wasn't great" and "abcd", each becoming a list of numbers such as 0.279, -0.05.

Here's how the process works:

  • You feed text into an embedding model
  • The model outputs a long list of numbers (the embedding)
  • Each number ranges from -1 to +1
  • These numbers represent different qualities or features of the input text

Understanding the Numbers

Each number in an embedding is essentially a "score" for some quality of the input text. However, here's the important caveat: we don't know precisely what each number represents.

Arrows label single numbers in the embedding as scores such as how "formal" the text is and how much it talks about fruit.

While it's helpful to imagine that one number might represent "how happy the text is" or "how much the text talks about oceans," these are just conceptual examples. The actual meaning of each dimension is learned by the model during training and isn't directly interpretable by humans.

VoyageAI for Embeddings

Since Anthropic doesn't currently provide embedding generation, the recommended provider is VoyageAI. You'll need to:

  • Sign up for a separate VoyageAI account
  • Get an API key (free to get started)
  • Add the key to your environment variables

The .env file open in an editor with two lines, ANTHROPIC_API_KEY and VOYAGE_API_KEY, each set to "MY_KEY".

In your .env file, add:

bash
VOYAGE_API_KEY="your_key_here"

Implementation

First, install the VoyageAI library:

bash
%pip install voyageai

Then set up the client and create a function to generate embeddings:

python
from dotenv import load_dotenv
import voyageai

load_dotenv()
client = voyageai.Client()

def generate_embedding(text, model="voyage-3-large", input_type="query"):
    result = client.embed([text], model=model, input_type=input_type)
    return result.embeddings[0]

Notebook cell that reads report.md, chunks it by section and embeds the first chunk, output starting -0.054, 0.015.

When you run this function on a text chunk, you'll get back a list of floating-point numbers representing the embedding. The process is quick and straightforward - the real challenge is understanding how to use these embeddings effectively in your RAG pipeline for finding the most relevant content.

Notebook cell embedding the first chunk of report.md; the output is a long list of decimals starting -0.054, 0.015.

The next step is learning how to compare embeddings to determine which chunks are most similar to a user's question, which forms the core of the semantic search process.