Loading
Loading

Now that we've covered the basics of RAG, text chunking, and embeddings, let's walk through the complete RAG pipeline step by step. This example will show you exactly how all these pieces work together to retrieve relevant information and generate responses.

Step 1: Chunk Your Source Text

First, we take our source document and break it into manageable chunks. For this example, we'll use two simple text sections:

  • Section 1: Medical Research - "This year saw significant strides in our understanding of XDR-47, a 'bug' we have not seen before."
  • Section 2: Software Engineering - "This division dedicated significant effort to studying various infection vectors in our distributed systems"

Step 2: Generate Embeddings

Next, we convert each text chunk into numerical embeddings using an embedding model. To make this easier to understand, let's imagine we have a perfect embedding model that always returns exactly two numbers, and we know what each number represents.

The two text chunks pass through an imaginary embedding model that outputs the two-number embeddings described below.

In our imaginary model:

  • The first number represents how much the text talks about the medical field
  • The second number represents how much the text talks about software engineering

For the medical research section, we might get [0.97, 0.34] - very medical-focused but with some software elements due to the word "bug". For the software engineering section, we get [0.30, 0.97] - heavily software-focused but with medical undertones from "infection vectors".

Normalization

The embedding API typically performs a normalization step that scales each vector to have a magnitude of 1.0. You don't need to worry about the math here - it's handled automatically. This gives us normalized vectors like [0.944, 0.331] and [0.295, 0.955].

Unit circle with Medical Research toward about medicine and Software Engineering toward about software, each arrow 1.0 long.

We can visualize these embeddings on a unit circle, where each point represents one of our text chunks.

Embeddings "0.944, 0.331" for medical research and "0.295, 0.955" for software engineering feeding a vector database.

Step 3: Store in Vector Database

We store these embeddings in a vector database - a specialized database optimized for storing, comparing, and searching through long lists of numbers like our embeddings.

The imaginary embedding model embeds the user's question as 0.1 and 0.89, kind of medicine related but focused on software.

At this point, we pause. All the work so far has been preprocessing that happens ahead of time. Now we wait for a user to submit a query.

Step 4: Process User Query

When a user asks a question like "I'm curious about the company. In particular, what did the software engineering dept do this year?", we run their query through the same embedding model.

The embed user query and find closest embeddings stage, noting "Company" is kind of medicine related but focused on software.

This query gets embedded as something like [0.1, 0.89] - low medical score, high software engineering score. After normalization, we get [0.112, 0.993].

Step 5: Find Similar Embeddings

We send the user's query embedding to our vector database and ask it to find the most similar stored embeddings.

Unit circle where the user query vector nearly overlaps the Software Engineering vector and sits far from Medical Research.

The database returns the software engineering section because it's the closest match to what the user asked about.

How Similarity Works: Cosine Similarity

The vector database uses cosine similarity to determine which embeddings are most similar. This measures the cosine of the angle between two vectors.

Unit circle with angle "a" from the user query to Software Engineering and "b" to Medical Research, plus cosine formulas.

Key points about cosine similarity:

  • Results range from -1 to 1
  • Values close to 1 mean high similarity
  • Values close to -1 mean very different
  • 0 means perpendicular (no relationship)

In our example, the cosine similarity between the user query and the software engineering chunk is 0.983 - very high similarity. The similarity with the medical research chunk is only 0.398 - much lower.

Cosine Distance

You'll often see "cosine distance" in vector database documentation. This is simply calculated as (1 - cosine similarity). With cosine distance:

  • Values close to 0 mean high similarity
  • Larger values mean less similarity

This adjustment makes the numbers easier to interpret in many contexts.

Step 6: Create the Final Prompt

Finally, we take the user's question and the most relevant text chunk we found, combine them into a prompt, and send it to Claude for a response.

Diagram of the user's question and the retrieved software engineering chunk feeding the prompt template quoted below.

The prompt might look like:

Answer the user's question about the financial document.

<user_question>
How many bugs did engineers fix this year?
</user_question>

<report>
## Section 2: Software Engineering
This division dedicated significant effort to studying various infection vectors in our distributed systems
</report>

And that's the complete RAG pipeline! The system successfully retrieved the most relevant information based on semantic similarity and provided it as context for generating an accurate response.