Loading
Loading

When building MCP servers, you need a way to test your functionality without connecting to a full application. The Python MCP SDK includes a built-in browser-based inspector that lets you debug and test your server in real-time.

Starting the Inspector

First, make sure your Python environment is activated (check your project's README for the exact command). Then run the inspector with:

bash
mcp dev mcp_server.py

This starts a development server on port 6277 and gives you a local URL to open in your browser. The inspector interface will load, showing the MCP Inspector dashboard.

MCP Inspector dashboard before connecting: transport type STDIO, command uv, a "Connect" button and status "Disconnected".

Important Note About the Interface

The pictures here and the video show version 1 of the inspector, but mcp dev now starts version 2, which needs Node.js 22.19 or later. In version 2, you turn on the switch on your server's card instead of clicking "Connect", the Tools tab lists your tools without a "List Tools" button, and "Run Tool" is called "Execute Tool".

Connecting and Testing Tools

Click the "Connect" button on the left side to start your MCP server. Once connected, you'll see a navigation bar with sections for Resources, Prompts, Tools, and other features.

MCP inspector after connecting, showing Connected status and tabs Resources, Prompts, Tools, Ping, Sampling and Roots.

To test your tools:

  • Navigate to the Tools section
  • Click "List Tools" to see all available tools
  • Select a tool to open its testing interface
  • Fill in the required parameters
  • Click "Run Tool" to execute and see results

MCP Inspector Tools tab listing the tools read_doc_contents and edit_document, each with a short description.

Testing Document Operations

For example, to test a document reading tool, you'd enter a document ID (like "deposition.md") and run the tool. The inspector shows the result, including any returned content or success messages.

MCP Inspector result for read_doc_contents on "deposition.md": "Success" and text starting "A report deposition covers".

You can chain operations to verify functionality. For instance, after editing a document by replacing text, you can immediately run the read tool again to confirm the changes were applied correctly.

Development Workflow

The inspector creates an efficient development loop:

  • Make changes to your MCP server code
  • Test individual tools through the inspector
  • Verify results without needing a full application setup
  • Debug issues in isolation

This tool becomes essential as you build more complex MCP servers. It eliminates the need to wire up your server to Claude or another application just to test basic functionality, making development much faster and more focused.