Loading

Important Note: Tool version strings can for all model versions can be found here: https://platform.claude.com/docs/en/agents-and-tools/tool-use/text-editor-tool

Loading

Claude comes with one built-in tool that you don't need to create from scratch: the text editor tool. This tool gives Claude the ability to work with files and directories just like you would in a standard text editor.

What the Text Editor Tool Can Do

The text editor tool provides Claude with a comprehensive set of file manipulation capabilities:

  • View file or directory contents
  • View specific ranges of lines in a file
  • Replace text in a file
  • Create new files
  • Insert text at specific lines in a file

The text editor tool is built into Claude, but only its schema, so you provide the implementation of the actual tool.

This dramatically expands Claude's abilities and essentially gives it the power to act as a software engineer right out of the gate.

Understanding the Implementation Requirements

Here's where things get a bit confusing: while the tool schema is built into Claude, you still need to provide the actual implementation. Think of it this way - Claude knows how to ask for file operations, but you need to write the code that actually performs those operations.

The text_editor_tool_schema JSON schema and a "Function" box showing three question marks, the function you must write.

When you use other tools, you write both the JSON schema and the function implementation. With the text editor tool, Claude provides the schema knowledge, but you must write functions to handle Claude's requests to create files, read directories, replace text, and so on.

Schema Versions

While the main schema is built into Claude, you do need to include a small schema stub when making requests. The exact schema depends on which Claude model you're using:

python
def get_text_edit_schema(model):
    if model.startswith("claude-3"):
        return {
            "type": "text_editor_20250124",
            "name": "str_replace_editor",
        }
    else:
        return {
            "type": "text_editor_20250728",
            "name": "str_replace_based_edit_tool",
        }

Code editor with main.py open, its only contents the function header "def greeting" and an empty line 2.

Claude sees this small schema and automatically expands it into the full text editor tool specification behind the scenes.

Practical Example

Let's see the text editor tool in action. When you ask Claude to work with files, it will use the tool to read, modify, and create files as needed.

For example, if you ask Claude to "Open the ./main.py file and summarize its contents", Claude will:

  1. Use the text editor tool to view the file
  2. Read the contents
  3. Provide you with a summary

You can take this further by asking Claude to modify files. For instance: "Open the ./main.py file and write out a function to calculate pi to the 5th digit. Then create a ./test.py file to test your implementation."

Claude will:

  1. View the existing main.py file
  2. Replace its contents with a new implementation including the pi calculation function
  3. Create a new test.py file with appropriate unit tests

Why Use the Text Editor Tool?

You might wonder why this tool exists when modern code editors already have AI assistants built in. The text editor tool becomes valuable in scenarios where:

  • You're building applications that need to programmatically edit files
  • You're working in environments without access to full-featured code editors
  • You want to integrate file editing capabilities directly into your Claude-powered applications

Essentially, the text editor tool lets you replicate much of the functionality of a fancy AI-powered code editor within your own applications, giving you fine-grained control over how Claude interacts with your file system.