Loading

Important note: Your organization must enable the Web Search tool in the settings console before using it. You can find this setting here: https://platform.claude.com/settings/capabilities

Loading

Claude includes a built-in web search tool that lets it search the internet for current or specialized information to answer user questions. Unlike other tools where you need to provide the implementation, Claude handles the entire search process automatically - you just need to provide a simple schema to enable it.

Our server asks about the latest quantum computing developments, then Claude searches the web and answers from three results.

Setting Up the Web Search Tool

To use the web search tool, you create a schema object with these required fields:

python
web_search_schema = {
    "type": "web_search_20250305",
    "name": "web_search", 
    "max_uses": 5
}

The max_uses field limits how many searches Claude can perform. Claude might do follow-up searches based on initial results, so this prevents excessive API calls. A single search returns multiple results, but Claude may decide additional searches are needed.

How the Response Works

When Claude uses the web search tool, the response contains several types of blocks:

  • Text blocks - Claude's explanation of what it's doing
  • ServerToolUseBlock - Shows the exact search query Claude used
  • WebSearchToolResultBlock - Contains the search results
  • WebSearchResultBlock - Individual search results with titles and URLs
  • Citation blocks - Text that supports Claude's statements

Response blocks with Claude's query "best exercises building leg muscle strength scientific research" and a nih.gov result.

The response structure lets you see exactly what Claude searched for and which sources it found. Citations include the specific text Claude used to support its answers, along with the source URLs.

Restricting Search Domains

You can limit searches to specific domains using the allowed_domains field. This is particularly useful when you want reliable, authoritative sources:

python
web_search_schema = {
    "type": "web_search_20250305",
    "name": "web_search",
    "max_uses": 5,
    "allowed_domains": ["nih.gov"]
}

For example, when asking about medical or exercise advice, restricting to domains like PubMed (nih.gov) ensures you get evidence-based information rather than random blog content.

PubMed home page with a search box and a note that it comprises more than 38 million citations for biomedical literature.

Rendering Search Results

The different block types in the response are designed for specific UI rendering:

  • Render text blocks as regular content
  • Display web search results as a list of sources at the top
  • Show citations inline with the text, including the source domain, page title, URL, and quoted text

Six nih.gov source cards at the top, then an Introduction paragraph ending in an inline citation of ncbi.nlm.nih.gov.

This structure helps users understand how Claude arrived at its answers and provides transparency about the sources being used. The citation format makes it clear which specific information came from which sources, building trust in the AI's responses.

Practical Usage

The web search tool works best for:

  • Current events and recent developments
  • Specialized information not in Claude's training data
  • Fact-checking and finding authoritative sources
  • Research tasks requiring up-to-date information

Simply include the schema in your tools array when making API calls, and Claude will automatically decide when a web search would help answer the user's question.