When building AI applications with Claude, you'll often need to give it access to real-time information or the ability to perform actions. This is where tool functions come in - they're Python functions that Claude can call when it needs additional data to help users.
The image above shows three essential tools we'll be implementing: getting the current date/time, adding duration to dates, and setting reminders. Let's start with the first one.
What Are Tool Functions?
A tool function is a plain Python function that gets executed automatically when Claude decides it needs extra information to help a user. For example, if someone asks "What time is it?", Claude would call your date/time tool to get the current time.
Here's an example of a weather tool function. Notice how it validates inputs and provides clear error messages - these are important best practices.
Best Practices for Tool Functions
When writing tool functions, follow these guidelines:
- Use descriptive names: Both your function name and parameter names should clearly indicate their purpose
- Validate inputs: Check that required parameters aren't empty or invalid, and raise errors when they are
- Provide meaningful error messages: Claude can see error messages and might retry the function call with corrected parameters
The validation is particularly important because Claude learns from errors. If you raise a clear error like "Location cannot be empty", Claude might try calling the function again with a proper location value.
Building Your First Tool Function
Let's create a function to get the current date and time. This function will accept a date format parameter so Claude can request the time in different formats:
def get_current_datetime(date_format="%Y-%m-%d %H:%M:%S"):
if not date_format:
raise ValueError("date_format cannot be empty")
return datetime.now().strftime(date_format)This function uses Python's datetime module to get the current time and format it according to the provided format string. The default format gives us year-month-day hour:minute:second.
You can test it with different formats:
# Default format: "2024-01-15 14:30:25"
get_current_datetime()
# Just hour and minute: "14:30"
get_current_datetime("%H:%M")The validation check ensures Claude can't pass an empty string for the date format. While this specific error is unlikely, it demonstrates the pattern of validating inputs and providing helpful error messages that Claude can learn from.
Next Steps
Creating the function is just the first step. Next, you'll need to write a JSON schema that describes the function to Claude, then integrate it into your chat system. This tool function approach gives Claude powerful capabilities while keeping your code organized and maintainable.