Loading
Loading

After writing your tool function, the next step is creating a JSON schema that tells Claude what arguments your function expects and how to use it. This schema acts as documentation that Claude reads to understand when and how to call your tools.

Understanding JSON Schema

JSON Schema isn't specific to AI or tool calling - it's a widely-used data validation specification that's been around for years. The AI community adopted it because it's a convenient way to describe function parameters and validate data.

JSON schema for a get_weather tool: input_schema is an object with a required string property "location".

The complete tool specification has three main parts:

  • name - A clear, descriptive name for your tool (like "get_weather")
  • description - What the tool does, when to use it, and what it returns
  • input_schema - The actual JSON schema describing the function's arguments

Writing Effective Descriptions

Your tool description is crucial for helping Claude understand when to use your function. Best practices include:

  • Aim for 3-4 sentences explaining what the tool does
  • Describe when Claude should use it
  • Explain what kind of data it returns
  • Provide detailed descriptions for each argument

Annotated get_weather tool schema with name, description and an input_schema describing a required location string.

The Easy Way to Generate Schemas

Instead of writing JSON schemas from scratch, you can use Claude itself to generate them. Here's the process:

  1. Copy your tool function code
  2. Go to Claude and ask it to write a JSON schema for tool calling
  3. Include the Anthropic documentation on tool use as context
  4. Let Claude generate a properly formatted schema following best practices

The prompt should be something like: "Write a valid JSON schema spec for the purposes of tool calling for this function. Follow the best practices listed in the attached documentation."

Claude.ai new chat with the prompt and get_current_datetime function in the message box, and a tool use documentation tab.

Implementing the Schema in Code

Once Claude generates your schema, copy it into your code file. Here's a good naming pattern to follow:

python
def get_current_datetime(date_format="%Y-%m-%d %H:%M:%S"):
    if not date_format:
        raise ValueError("date_format cannot be empty")
    return datetime.now().strftime(date_format)

get_current_datetime_schema = {
    "name": "get_current_datetime",
    "description": "Returns the current date and time formatted according to the specified format",
    "input_schema": {
        "type": "object",
        "properties": {
            "date_format": {
                "type": "string",
                "description": "A string specifying the format of the returned datetime. Uses Python's strftime format codes.",
                "default": "%Y-%m-%d %H:%M:%S"
            }
        },
        "required": []
    }
}

Use the pattern of function_name followed by function_name_schema to keep your schemas organized and easy to match with their corresponding functions.

Adding Type Safety

For better type checking, import and use the ToolParam type from the Anthropic library:

python
from anthropic.types import ToolParam

get_current_datetime_schema = ToolParam({
    "name": "get_current_datetime",
    "description": "Returns the current date and time formatted according to the specified format",
    # ... rest of schema
})

While not strictly necessary for functionality, this prevents type errors when you use the schema with Claude's API and makes your code more robust.