Loading
Loading

Adding multiple tools to your Claude implementation becomes straightforward once you have the core tool-handling infrastructure in place. This tutorial shows how to integrate additional tools by following a simple pattern.

The three tools we need: get the current date time, add duration to date time and set a reminder, described below.

The Tools We're Adding

We need three main capabilities for our reminder system:

  • Get current date time - Claude needs to know the current date and time
  • Add duration to date time - Claude isn't perfect with date time addition
  • Set a reminder - Need a way to set a reminder

The good news is that most of the implementation work is already done. The add_duration_to_datetime function and set_reminder function are provided, along with their corresponding schemas.

Adding Tools to the Conversation

First, update the run_conversation function to include the new tool schemas in the tools list:

python
response = chat(messages, tools=[
    get_current_datetime_schema,
    add_duration_to_datetime_schema,
    set_reminder_schema
])

This tells Claude about all three available tools it can use during the conversation.

Updating the Tool Router

Next, modify the run_tool function to handle the new tool calls. Add elif cases for each new tool:

python
def run_tool(tool_name, tool_input):
    if tool_name == "get_current_datetime":
        return get_current_datetime(**tool_input)
    elif tool_name == "add_duration_to_datetime":
        return add_duration_to_datetime(**tool_input)
    elif tool_name == "set_reminder":
        return set_reminder(**tool_input)

The pattern is simple: check the tool name, call the corresponding function with the provided input, and return the result.

Testing Multiple Tool Usage

To test the system, try a request that requires multiple tools: "Set a reminder for my doctors appointment. Its 177 days after Jan 1st, 2050."

This request forces Claude to:

  1. Calculate the date (using add_duration_to_datetime)
  2. Set the reminder (using set_reminder)

Notebook output in which set_reminder prints "Setting the following reminder for 2050-06-27T00:00:00: Doctor's appointment".

Claude handles this by first explaining what it needs to do, then making the appropriate tool calls in sequence. The conversation shows Claude calculating June 27, 2050 as the target date, then setting the reminder for that date.

Understanding the Message Flow

When you examine the conversation history, you'll see the complete message structure:

  • User message with the request
  • Assistant message containing both text and tool use blocks
  • Tool result messages
  • Follow-up assistant messages

Each assistant message pairs a TextBlock with a ToolUseBlock, and a tool result is "Monday, June 27, 2050 12:00:00 AM".

This demonstrates how Claude can include multiple blocks in a single message - combining explanatory text with tool usage requests.

The Simple Pattern for Adding Tools

Once you have the core tool infrastructure, adding new tools follows this pattern:

  1. Create the tool function implementation
  2. Define the tool schema
  3. Add the schema to the tools list in run_conversation
  4. Add a case for the tool in run_tool

This modular approach makes it easy to expand your AI assistant's capabilities without restructuring existing code. Each new tool integrates seamlessly with the existing conversation flow and tool-handling logic.